# Commands Claude Tag understands
Source: https://claude.com/docs/claude-tag/users/commands

A few exact, bang-prefixed words after an @-mention run a fixed action instead of starting a normal turn: see the command list, get the link to a channel's settings page, restart a stuck or wrong-context session, check whether Claude is still working in a thread or channel, mute or unmute a thread, turn fast mode on or off, send feedback, list a channel's routines, and fork a thread's conversation into a new thread, here or in another channel.

A command is `@Claude` followed immediately by one of a few exact words starting with `!`. Claude matches the message against that word and runs a fixed action instead of starting a normal turn.

`!help`, `!configure`, `!restart`, `!status`, `!mute`, and `!unmute` must stand alone: adding extra words, as in `!restart` with words tacked on, makes the message an ordinary prompt instead. `!fast` runs alone or with `on` or `off`. `!feedback` and `!fork` accept text after the command, and `!scheduled` accepts a channel mention or ID.

## See the commands available to you

```text wrap theme={null}
@Claude !help
```

Claude replies with the commands it understands in your workspace. The list can differ by workspace, since a command can be enabled for some workspaces and not others.

In a [Slack Connect channel](/docs/claude-tag/admins/restrict-access#slack-connect-channels), one shared with another company, only `!help`, `!mute`, `!unmute`, `!restart`, and `!fast` work, and people from the other company can use only `!help`.

## Get the link to configure a channel

```text wrap theme={null}
@Claude !configure
```

Run `!configure` in a channel, and Claude replies in the thread with a link to that channel's Configure page on claude.ai. On that page you [tailor how Claude works in the channel](/docs/claude-tag/users/good-habits#configure-claude-for-a-channel), for example by editing its channel instructions, and it's the same page the **Configure** link in the footer of any Claude reply opens. In a DM with Claude there are no per-channel settings, so Claude replies there with a link to [Claude Tag admin settings](https://claude.ai/admin-settings/claude-tag) instead.

## Restart a stuck or wrong-context session

```text wrap theme={null}
@Claude !restart
```

Use this when a session is stuck, or when it's carrying context you don't want the next reply to build on. Claude archives the current session and starts a fresh one in its place.

Every thread Claude takes part in runs a session of its own, holding that one conversation. Some channels have one more session on top of the per-thread ones. That session belongs to the channel itself, and it's the session Claude works from at the channel's top level, outside any thread. When Claude [replies to a top-level message no one mentioned it in](/docs/claude-tag/users/when-claude-responds), the channel's session is the one replying.

Where you run `!restart` picks which session gets replaced:

* **In a thread**, `!restart` replaces that thread's session. The fresh session rereads the thread, so it keeps what's in the messages and drops everything else the old one was carrying.
* **At a channel's top level**, `!restart` replaces the channel's session. The fresh session picks up from where the old one left off. In a channel without a session of its own, Claude restarts nothing and tells you so in a note only you can see.

Claude confirms once the replacement session is ready. If the restart can't complete, Claude tells you and you can run `!restart` again.

You need the same access to run `!restart` that you'd need to message the session directly; someone who can only observe a thread can't restart it.

## Check whether Claude is still working

```text wrap theme={null}
@Claude !status
```

Use this when Claude has gone quiet and you want to know whether it's still on the task before you follow up or [restart the session](#restart-a-stuck-or-wrong-context-session). Claude answers with a short note only you can see, and never posts that answer for others in the conversation. Checking doesn't interrupt work in progress or count as a new request. The note doesn't quote the conversation or say what Claude is working on.

The note opens with a heading that says whether it covers this thread, this channel, or this DM, then gives Claude's status there:

```text wrap theme={null}
Claude in this thread
I'm still working in this thread (started 6m ago).
• Muted: no (mute with `!mute`)
```

## Mute or unmute a thread

```text wrap theme={null}
@Claude !mute
```

Run `!mute` in a thread Claude is part of, and Claude stops replying there. Muting is per thread by design. Other threads, the channel's top level, [routine](/docs/claude-tag/users/proactivity) posts, and service notices are unaffected.

There's no channel-level mute. If you run `!mute` at a channel's top level, Claude posts this hint:

```text wrap theme={null}
:mute: Muting works per thread — reply `@Claude !mute` (or `!unmute`) inside the thread you mean.
```

To quiet unprompted replies across a whole channel, set its [**How Claude participates**](/docs/claude-tag/users/when-claude-responds#turn-automatic-replies-on-or-off) setting to **Only when @-mentioned**.

Unmute the same way:

```text wrap theme={null}
@Claude !unmute
```

A muted thread also unmutes when you @-mention Claude there with a request, so you don't need `!unmute` before asking something new. Checking on Claude with [`!status`](#check-whether-claude-is-still-working) leaves the thread muted.

You need the same access to mute or unmute a thread that you'd need to message Claude there.

### Thumbs-down button and muting

Some of Claude's replies carry a thumbs-up and a thumbs-down button for rating the reply. When someone selects the thumbs-down button, Claude mutes that thread and stops posting there. Claude then posts a notice in the thread that begins `:mute: Claude is muted in this thread`.

A 👎 emoji reaction on one of Claude's replies doesn't mute the thread.

To bring Claude back, send `@Claude !unmute` in the thread, or @-mention Claude there with your next request.

To get a corrected answer, @-mention Claude in the thread and say what was wrong. The mention also unmutes the thread.

## Turn fast mode on or off

```text wrap theme={null}
@Claude !fast
@Claude !fast off
```

`!fast` turns on [fast mode](/docs/claude-tag/users/models#run-a-thread-in-fast-mode), which gives faster output at a higher cost per token. `!fast on` does the same, and `!fast off` returns to standard speed. Any other text after `!fast` makes the message an ordinary prompt.

Fast mode runs on Opus models, so `!fast` can change the session's model as well as its speed. The footer of each Claude reply names the model the session is on.

* **If the session is on an Opus model**, it stays on that model
* **If the session is on another model, such as Sonnet**, Claude switches it to the newest Opus model [you can use](/docs/claude-tag/users/models#which-models-you-can-use). The session stays on that model after `!fast off`. To go back, [ask Claude to switch models](/docs/claude-tag/users/models#switch-the-model-in-a-thread).

In both cases, replies speed up only if that Opus version [supports fast mode](https://code.claude.com/docs/en/fast-mode).

The command changes a different [session](/docs/claude-tag/concepts/glossary#session) depending on where you send it:

* **In a thread**, it changes that thread's session. In a channel thread Claude isn't part of yet, `!fast` starts the thread's session in fast mode and switches its model the same way, so your next request there runs fast from the start.
* **At a channel's top level**, it changes the channel's own session, the one Claude works from outside any thread. Thread sessions keep their speed. Claude's confirmation appears as a reply under your command. To turn fast mode off again, send `!fast off` at the top level, not in that reply thread.
* **In a direct message**, it works only inside a thread where Claude is already working

Claude confirms with a reply that everyone in the conversation can see. At a channel's top level, the reply says "channel" in place of "thread". When Claude switches the model, the reply also names the new model, as in this example.

```text wrap theme={null}
Fast mode is on for this thread. Switched to claude-opus-5-5, since the previous model has no fast mode.
```

If the session was on another model, such as Sonnet, and the reply says only `Fast mode is on for this thread.`, Claude couldn't switch the model. The session keeps its model, and replies on that model stay at standard speed. One cause is that no Opus model is among the models you can use.

When Claude doesn't apply the command, its reply says why:

| Claude replies | What to do |
| :- | :- |
| `Fast mode isn't turned on for this organization. An organization owner can turn it on.` | Ask an Owner to [allow fast mode](/docs/claude-tag/admins/customize#allow-fast-mode) |
| `Fast mode can't be changed for organizations with restricted compliance settings.` | Work at standard speed. Your organization's compliance settings don't allow fast mode. |
| `Fast mode isn't available for this session.` | Run the command in a new thread. If Claude gives the same reply there, fast mode isn't available in this channel. |
| `Only a workspace member who can use Claude here can change fast mode.` | Ask a full member of the workspace who can message Claude in this channel to run the command |
| `No session is running in this channel.` | Run `!fast` in a thread. You ran it at the top level of a channel that has no session of its own. |
| `No session is running here, so there is nothing to switch.` | You ran `!fast off` in a thread where Claude has no session. If you turned fast mode on at the channel's top level, send `@Claude !fast off` at the top level too, not as a reply under Claude's confirmation. Otherwise do nothing, because a new session in the thread starts at standard speed. |
| `Sorry, I couldn't change fast mode. Please try again.` | Run the command again |

## Send feedback

```text wrap theme={null}
@Claude !feedback
```

Opens a form in Slack for sending feedback on Claude Tag to the team that builds it, along with a note on what the report includes. Add words after `!feedback` and Claude carries them into the form as a starting draft, which you can still edit before submitting:

```text wrap theme={null}
@Claude !feedback the channel summary skipped the pinned thread
```

## List the routines in a channel

```text wrap theme={null}
@Claude !scheduled
```

Claude replies in the thread with the [routines](/docs/claude-tag/users/proactivity) set up in the channel: the scheduled jobs, watched channels, and other standing work it runs there. The list covers only that channel's routines.

* **For the current channel**, run `!scheduled` in that channel.
* **For another channel**, add the channel mention or its ID, as in `@Claude !scheduled #other-channel`. You need to be a member of that channel, and it must belong to your organization. Claude sends the list in a reply only you can see, so that channel's routines aren't posted for everyone in the channel where you asked.

If the single word after `!scheduled` isn't a channel mention or ID, Claude replies with how to use the command. Adding two or more words makes the message an ordinary prompt that starts a normal turn instead.

`!routines`, the command's earlier name, works the same way.

## Fork a thread

```text wrap theme={null}
@Claude !fork <prompt>
@Claude !fork #channel <prompt>
```

Run `!fork` from inside a thread Claude is part of, and Claude continues that conversation in a new thread. Leave the channel out to start the new thread in the same channel, or name a channel to continue the conversation there. Use it when a discussion outgrows its thread: a bug report that turns out to belong in the owning team's channel, a request that another team should pick up, or a side question that deserves its own thread.

The fork starts a new thread in Slack and links the two threads together:

* **In the new thread's channel**, Claude posts a new top-level message that links back to the original thread and carries your prompt, then continues in the replies under it. The new conversation starts with the original thread as background, so nobody has to re-explain.
* **Back in the original thread**, Claude replies with a link to the new thread, so anyone following along can see where the conversation continued.

The prompt is required, and it kicks off the new thread: Claude starts working on it there right away.

To fork into another channel, pick it from Slack's `#` autocomplete so it arrives as a channel mention. The channel must be public, and both you and Claude must be members of it; invite Claude with `/invite @Claude` first if it isn't there yet. On Enterprise Grid, a public channel in another workspace of your grid also works when that workspace is paired to the same Claude organization, but a channel shared across workspaces doesn't.

`!fork` works from threads in public channels only. Threads in private channels, DMs, and group DMs can't be forked, since forking would carry the conversation to a different audience.

If the fork can't be set up, Claude replies with a note only you can see, and nothing is posted in either channel.

## Related resources

* [Set up routines](/docs/claude-tag/users/proactivity): the standing work `!scheduled` lists, and how to create, edit, or disable it
* [Control when Claude Tag responds](/docs/claude-tag/users/when-claude-responds): what makes Claude reply without any command or mention at all
* [Restrict where Claude Tag operates](/docs/claude-tag/admins/restrict-access): the admin controls that decide who can message Claude at all, including its commands