# Get started
Source: https://claude.com/docs/claude-tag/users/getting-started

Claude Tag works in your Slack channels. See how to check it's on, send your first message, what it can read, and why DMs work differently.

[Claude Tag](https://claude.com/product/tag) is Claude working in your Slack workspace. You hand it work by writing a message where Claude is, and Claude carries it out in that thread. An `@Claude` mention guarantees a response in a channel, but it isn't required everywhere. One-to-one DMs and threads Claude is already in reach it without one. There's nothing for you to install or configure; if `@Claude` is in your channel, you can use it (unless your admin has [restricted who can invoke Claude](/docs/claude-tag/admins/restrict-access#restrict-who-can-use-claude)).

## When to tag Claude in a channel versus a DM

Where you tag Claude decides whose tools it uses and who sees the result.

* **Channel** for shared team work. The work happens in the open, so anything Claude does in the thread, including its checklist and results, is visible to everyone in the channel, and anyone can reply to steer the work. An admin sets what Claude can reach in each channel, and everyone who asks there gets the same access. By default you don't need a Claude account to tag Claude in a channel; the work bills to the organization. An admin can [restrict who can invoke Claude](/docs/claude-tag/admins/restrict-access#restrict-who-can-use-claude).
  * Example: `@Claude where are we on the launch checklist? Pull what's still open from this channel and #design-review.`
* **DM** for personal tasks. A one-to-one DM with Claude runs on your own claude.ai account with [your own connectors](/docs/connectors/getting-started). Every DM message reaches Claude without an @-mention. You can also DM Claude questions about getting started, like how to word a task or what to try first.
  * Example: `Pull my afternoon meetings from my calendar and draft a one-line prep note for each.`
* **Group DM** for shared work among a few people, without creating a channel. Claude uses the access an admin set for the workspace and the organization, and the work bills to the organization. See [Use Claude Tag in a group DM](/docs/claude-tag/users/group-dms).
  * Example: `@Claude draft a rollout checklist for the pricing page change.`

See [team channels and personal DMs](/docs/claude-tag/concepts/how-it-works#team-channels-and-personal-dms) for the full comparison.

If your workspace previously used the earlier Claude in Slack app, see [how Claude Tag differs](/docs/claude-tag/admins/migrate-from-earlier) for what has changed.

## Add Claude to a channel

Claude only works in channels it's been added to. To add it, run:

```text wrap theme={null}
/invite @Claude
```

Run the command in the channel's message box. Slack rejects `/invite` sent from inside a thread.

Or mention `@Claude` in a message; Slack will prompt you to add it.

If Slack says "You don't have permission to invite people to this channel", the channel or workspace limits who can add people. In Slack, open **Channel details** → **Agents & apps** (called **Integrations** in some Slack versions), select **Add**, and pick **Claude**. Or ask someone who can add people to the channel to add Claude.

## Check that Claude is working

Mention `@Claude` in any channel where it's been added. In the Slack message box, send:

```text wrap theme={null}
@Claude what can you access from this channel?
```

A reply means it's running there, and the answer tells you what it can reach.

### What you see when Claude first joins a channel

When a person first invites Claude to a channel, it posts a short intro on its own: it reads the channel's history and suggests a few tasks it could pick up. The intro doesn't post when a bot adds Claude, in org-shared channels, or in channels that already have memory.

The footer under each reply names the model that handled it. You can [choose a different model](/docs/claude-tag/users/models) yourself, and admins [set the default model for each channel](/docs/claude-tag/admins/customize#choose-the-model-for-a-scope). In a channel, the footer also has a **Configure** link; open it to [tailor how Claude works in this channel](/docs/claude-tag/users/good-habits#configure-claude-for-a-channel). Replies in DMs and in org-shared channels have no Configure link.

| If you see | It means | Do this |
| :- | :- | :- |
| Typing `@Claude` doesn't show **Claude** with an **APP** badge in the suggestion list | The Claude app isn't installed in your workspace | Ask your Slack admin to install the Claude app, and send them [the installation guide](/docs/claude-tag/admins/setup-overview#pair-your-slack-workspace) |
| The mention sends but Claude doesn't reply | Setup isn't finished for this channel | Ask your Claude organization admin to enable Claude Tag for this channel, and send them [the setup guide](/docs/claude-tag/admins/setup-overview) with the channel name |
| Claude replies "I couldn't find a Claude Code environment for your account" | Claude couldn't resolve an environment for this DM; one-to-one DMs run on your account rather than the organization's | Mention Claude again. If it keeps happening, see [I get an environment error in a DM](/docs/claude-tag/users/troubleshooting#i-get-an-environment-error-in-a-dm) |

## Hand Claude a task

Every interaction has the same shape. You mention `@Claude` with a task, Claude works on it in the thread, and Claude posts the result there.

```text wrap theme={null}
@Claude learn what you can about my role from this workspace, then tell me three tasks you could take off my plate this week.
```

A working indicator appears at the bottom of the thread when Claude picks the task up, and it replies with results; a multi-step task also gets a checklist it updates as it works. A quiet thread under the indicator means Claude is working, not stuck; long tasks can take a minute or more before the first reply. To interrupt Claude in a channel thread, select **Stop** on the indicator; a DM shows an "is thinking…" line with no **Stop** button.

Once Claude is in a thread, you don't need to @-mention it again; it reads every reply in that thread.

Read Claude's work before you use it, in proportion to what's at stake. A summary you can skim; something going to a customer or changing a system gets a careful read. If a result needs checking, ask it to show its work in the same thread.

Tasks run in the cloud, so Claude keeps working after you close Slack.

Replies in the thread reach Claude without re-mentioning. If the thread looks idle, Claude is usually still working; see [how to read its progress](/docs/claude-tag/concepts/how-it-works#track-claude%E2%80%99s-progress).

## What Claude can see

After you've handed Claude a task, the first question is what it has to work with. The short version: it reads the thread you tagged it in, it can search your workspace's public channels, and anything beyond Slack depends on what your admin connected.

| What you give Claude | Can Claude read it? |
| :- | :- |
| Messages in this thread | Yes. Mentioning it mid-thread also gives it the thread's earlier messages |
| A file you attach (image, screenshot, PDF, or another type) | Yes, up to a size limit that depends on the file type. See [Files you attach](#files-you-attach) |
| Other public channels in your workspace | By searching only, the same way a person searches Slack; Claude can find a message by keyword but can't read a channel's full history unless it's been added there |
| Private channels and DMs | Only from inside them. Adding Claude to a private channel lets it work there, but the channel stays unreadable from any other channel or DM. |
| A link you paste, like a Google Doc or a webpage | If your admin allowed that site for this channel, or, for a file behind your own login, if you've [allowed Claude to use your connectors](/docs/claude-tag/concepts/personal-connectors). If neither applies, Claude tells you it can't reach it. |
| A Slack canvas | No |
| A message you edited after sending | Yes. Each edit sends Claude a note showing the text before and after the edit. An edit never starts a new task on its own, so to be sure a correction is picked up, say it in a new reply; see [Reply in the thread to steer](/docs/claude-tag/concepts/how-it-works#reply-in-the-thread-to-steer) |

The fastest way to find out for your channel is to ask: `@Claude can you read the doc I just linked?` gets you a yes or a "that site isn't allowed here."

### Files you attach

Claude reads images and PDFs directly. It puts any other file type in its working files and opens it from there when the task needs it. Claude accepts files within these limits.

* **Images**: up to about 3.75 MB each
* **PDFs**: up to 5 MB each
* **Other files** (spreadsheets, code, archives, documents): up to 100 MB each
* **Number of files**: up to 5 per message. Claude ignores any beyond the fifth.

Claude can't read an image or PDF over its limit and answers from the rest of your message. To hand Claude a larger image or PDF, resize the image, split the PDF, or paste the text.

> [!NOTE]
>
> Slack doesn't expose personal account settings (your sidebar, notification preferences, channel membership, or DMs between you and other people) to apps. If you want help organizing channels, paste or screenshot the list and Claude can propose a scheme you apply yourself.

### Which messages Claude reads

* An @-mention guarantees a response. Claude may also respond to a message that doesn't mention it when it judges a reply is warranted; include the mention to guarantee one. It receives the thread's root message and earlier replies for context when you mention it mid-thread; for details on the window, refer to [what Claude sees when you mention it](/docs/claude-tag/concepts/how-it-works#conversation-context).
* Once mentioned in a thread, Claude follows the rest of that thread and may reply without another mention.
* While working on a task, Claude can search the workspace's public channels by keyword, the same way a person searches Slack. It can't read a channel's full history unless it's been added there.

To quiet Claude in a thread or remove it from a channel, see [Control when Claude Tag responds](/docs/claude-tag/users/when-claude-responds).

## Give Claude standing instructions

Set instructions for a channel by telling Claude there, the way you'd ask anyone on the team:

```text wrap theme={null}
@Claude remember for this channel: keep replies short, and always include a link to the source.
```

The instruction saves to [channel memory](/docs/claude-tag/users/memory) and applies to everyone's threads in the channel. Verify with "what do you remember about this channel?"

## Related resources

* [Use case library](/docs/claude-tag/users/use-cases): every shape of work, each with the prompts to paste
* [Good habits](/docs/claude-tag/users/good-habits): how to write tasks that finish
* [Set up routines](/docs/claude-tag/users/proactivity): once a task works, have Claude run it on its own schedule
* [Commands](/docs/claude-tag/users/commands): exact words starting with `!` that run a fixed action, like `!restart` for a stuck session
* [Personal connectors in channels](/docs/claude-tag/concepts/personal-connectors): how Claude can use your own claude.ai connectors for a task you hand it in a channel