# Good habits for working with Claude Tag
Source: https://claude.com/docs/claude-tag/users/good-habits

Name the outcome, give every task a definition of done, and pick the right channel. See how to write tasks Claude can finish and how to keep many threads reviewable.

Tasks should have a verifiable end state. Claude runs each one in its own thread, and a thread closes when someone can confirm the work is done. A task without that end state produces an open-ended report, and the thread stays open while you decide what to do with it.

The habits here are for anyone who tags Claude in from Slack.

## Work in the open

Claude is most useful when the work is somewhere the team can see, steer, and build on. A few mindsets make that the default rather than something you remember to do.

* **Work in public.** Assume everyone in the channel can read the thread, including its checklist and results. Anything your team writes down, like decisions, conventions, and postmortems, is context Claude can use. Knowledge that lives in DMs or was only said aloud is invisible to it. Put anything personal in a DM instead.
* **Share control.** Replying in a thread someone else started is how work moves. Redirect the approach, add what the requester didn't know, or pick up the result and run with it.
* **Grant broad access.** A channel with more connections (the tools an admin linked for this channel, like GitHub or Drive) produces more useful results, because Claude can join more sources together. The connections are scoped to the agent's identity, so granting them to a channel does not expose anyone's personal data.
* **Name the outcome.** Say what you want done and let Claude work out the steps. Give the task a [definition of done](#give-every-task-a-definition-of-done).
* **Tolerate the mess.** A first draft posted in the thread is more useful than a polished one in a DM.

### Mentioning people who aren't in the channel

Claude can't add anyone to a channel, and it doesn't decide whether a mentioned person is notified. Slack's prompt to invite or notify someone who isn't in the channel appears only for messages you type yourself; it never applies to messages Claude posts. Slack delivers Claude's mention the way it delivers any app-posted message. In a public channel, the person is notified in their Activity view even though they haven't joined. In a private channel, they aren't notified and can't see the message until someone invites them. If you want someone to follow a thread Claude is working in, invite them yourself.

### Mentioning a user group

Ask Claude to notify a user group, such as an on-call rotation. Claude mentions the group, and Slack notifies its members. If Claude writes the group's @handle as plain text instead of mentioning the group, Slack notifies no one, so ask Claude to notify the group rather than to include its handle.

If Claude replies with re-approval guidance instead of mentioning the group, your workspace's Claude app predates a Slack permission that group mentions need. Ask a Slack admin to re-approve the app, and send them [Slack app permissions](/docs/claude-tag/admins/troubleshooting#slack-app-permissions).

Claude never pings @channel, @here, or @everyone.

## Write tasks that close

The phrasing of a task determines whether it has a verifiable end state, what form the result takes, and how Claude responds while working on it.

### Name the outcome, not the activity

A task like "post the project status and tag me when it's up" has an end state Claude can verify; "look at this" does not, and invites an open-ended report. Put the verifiable outcome in the first sentence of the task.

### How much detail to give

Claude [reads the thread you tag it in, can search the workspace's public channels, and works with the channel's connections](/docs/claude-tag/users/getting-started#what-claude-can-see). If the background for your task is already in a thread, channel, or connected tool, link to it and state the outcome you want in one sentence. You don't need to restate the background.

```text wrap theme={null}
@Claude take over the bug in the thread linked above. Fix it and open a draft PR.
```

When a mistake would be costly to undo, give Claude more detail. Write the detail as constraints: name the rules the change must respect, the checks that count as verification, and what the work must not touch.

```text wrap theme={null}
@Claude migrate the export config to the new schema. Hard rules: no behavior change, don't touch the billing module, and every old config key keeps working as an alias. Done means the full test suite passes, not only the export tests.
```

> [!WARNING]
>
> Constraints in a task steer Claude but don't restrict Claude from performing a specific action. Anything you type to Claude goes into its working context, where it can be forgotten or overridden. If there are actions Claude must not take, enforce them outside the conversation, with controls like repository permissions, branch protection rules, and required checks.

### Give every task a definition of done

Starting a thread costs one sentence. Closing it costs your attention, because you read the output, decide whether it's right, and reply.

Without a stated end condition, Claude can't declare the thread finished and you can't stop checking it. The end condition you write determines who can close the thread, and the table matches each kind of condition to who closes it.

| End condition | Who closes it | Example |
| :- | :- | :- |
| An objective check passes | Claude, on its own | "Done when CI is green" |
| You approve a prepared result | You, one click | "Draft the status memo and post it here for approval" |
| You choose between options | You, one word | "Research approaches A and B and recommend one" |
| No verifiable condition exists | No one | Reframe it as a question instead of a task |

Two refinements make the table work in practice:

* **The condition must be observable by Claude.** "Done when CI is green" requires access to CI. If the proof lives in a system the channel isn't connected to, change the condition to one you close yourself.
* **Spell out everything the condition includes.** "Babysit this PR until it merges" can produce a merge the moment approvals arrive, before open review comments are addressed. If the full condition is approvals present, comments resolved, and your final go-ahead, write all three into the task.

For tasks Claude closes itself, ask it to attach proof, such as the source link, the chart, the test output, or the diff. With that proof, you can confirm the work without going through every step Claude took.

For long-running work, make getting the deliverable somewhere durable part of the definition. Post the file to the thread, push the branch, or open the draft pull request as it goes. See [what survives between replies](/docs/claude-tag/concepts/how-it-works#what-survives-between-replies).

Calibrate over time. Check everything it produces in a new channel at first, and widen what it closes on its own as its output holds up under review.

### Say which decisions come back to you

Tell Claude which decisions it can make on its own and which ones it must bring to you before acting. If you don't, Claude judges each case itself. It may make a change you wanted to see first, or stop to ask so often that it spends most of the task waiting for your replies.

```text wrap theme={null}
@Claude update the retry logic the way this thread decided. Handle test failures and lint yourself. Come back to me before changing any public interface, and for anything you're not sure is in scope.
```

> [!WARNING]
>
> These instructions steer Claude but don't restrict Claude from deciding on its own. A decision that must come back to you needs an enforced control too, such as branch protection for merges.

Once you've seen and verified Claude's output over several tasks, you can let it make more decisions without checking in, the same way you widen [what it closes on its own](#give-every-task-a-definition-of-done).

### Specify the output format for anything recurring

A monitor or digest that posts on a schedule posts to the channel repeatedly, so spell out the shape you want each post to take. Say how long each item should be, give it the status legend to use, and tell it what to leave out, so the channel can read every post at a glance.

```text wrap theme={null}
@Claude every 6 hours, check #alerts and post one line per item: 🔴 needs a person, 🟡 watch, 🟢 fine. Skip 🟢 unless something changed.
```

Once a post matches the format you want, you can also point at it directly: "use the format from your 9am post going forward."

### Steer Claude Tag explicitly

Claude adapts to instructions, but it won't guess that you want it to. Tell it how to behave in this channel and ask it to remember. That works in both directions, whether you want more structure or less noise:

```text wrap theme={null}
@Claude remember for this channel: always format reports as a table, and ask before posting anything longer than a screen.
```

```text wrap theme={null}
@Claude remember for this channel: keep replies to three sentences unless someone asks for detail.
```

Verify what stuck by asking what it remembers about the channel. See [What Claude Tag remembers](/docs/claude-tag/users/memory).

## Work in the right place

Where you start a thread determines what Claude can reach, who else can pick the work up, and which standing conventions apply.

### Start a new thread for a new task

Each thread runs its own session, and the session carries the whole conversation into every reply. Keep follow-ups on the same task in the same thread, where Claude already has the context.

Start a new thread for each new task. The fresh session begins with full room for the work, picks up any configuration changes made since the old thread began, and keeps each piece of work reviewable on its own. A thread that accumulates many tasks eventually [grows past what one session can hold](/docs/claude-tag/users/troubleshooting#this-conversation-is-too-long-for-me-to-process).

To start several independent tasks from inside an existing thread, [ask Claude to open a thread for each](/docs/claude-tag/users/prompt-library#fan-out-work-across-threads). To continue the current discussion in a fresh thread, run [`!fork`](/docs/claude-tag/users/commands#fork-a-thread).

### Pick the right surface

Channel access belongs to the channel, and access in a one-to-one DM belongs to you. A channel can also be yours alone. Create one with just you and Claude in it, and it works the same way a team channel does. The table compares the three surfaces. For a group DM, see [Use Claude Tag in a group DM](/docs/claude-tag/users/group-dms).

| | A team channel | Your own channel | A one-to-one DM |
| :- | :- | :- | :- |
| Access | The channel's connections, set by an admin | The channel's connections, set by an admin | Your own claude.ai connectors |
| Memory | Channel memory the team builds | Channel memory you build | Outside channel and workspace memory |
| Who sees the work | Everyone in the channel | You, plus anyone you invite | You |
| Billing | The organization | The organization | Your seat |
| Best for | Shared work the team should see and steer | Your own questions, digests, and follow-ups, kept where a teammate can pick them up | Personal tasks on your own connections, or data that shouldn't run through a shared channel connection |

[Routines](/docs/claude-tag/users/proactivity) belong to a channel too. You set standing work up in the channel where it should post, and it runs with that channel's connections. [Work from your own channel](/docs/claude-tag/users/use-cases/your-own-channel) shows what a channel of your own is good for.

A DM can still answer questions about a public channel when the answer should stay private. Name the channel in the DM, as in `summarize the last week of #product-feedback`. Claude's Slack search covers public channels in this workspace from a DM the same as from a channel, so the DM advantage is privacy of the answer, not broader reach. Workspace search is unavailable in [channels that include guests](/docs/claude-tag/admins/restrict-access#restrict-guest-channels), so ask from a DM or from a channel without guests.

Reading a public channel's full history, rather than what search finds, needs Claude to be a member of that channel. If it says it can't read a public channel, `/invite @Claude` from inside that channel adds it.

Claude can also post into other public channels, and the rules depend on where you ask. See [What Claude can do in other channels](/docs/claude-tag/concepts/how-it-works#what-claude-can-do-in-other-channels).

A private channel is readable only from inside it. Inviting Claude lets it work in that channel, but Claude can't read the private channel's messages from any other channel or DM. To ask about a private channel, ask in that channel.

Claude can't post into a channel in a different workspace. In a [Slack Connect channel](/docs/claude-tag/admins/restrict-access#slack-connect-channels), one shared with another company, Claude answers only if an Owner or a Claude Tag admin has turned it on there, and then with [limited access](/docs/claude-tag/admins/restrict-access#what-access-claude-has-in-a-slack-connect-channel).

When more than one surface would work, prefer a channel. Work that happens there compounds, because Claude can draw on it in later threads and teammates can find it, redirect it, or build on it.

If Claude says it can't reach something in a channel, the channel likely wasn't granted that access. See [How agent identity works](/docs/claude-tag/concepts/agent-identity).

### Teach Claude something that sticks

When Claude gets something wrong, or learns something worth keeping, where you put the fix decides who else benefits and whether you can do it yourself.

| You want Claude to know | Put it in | Who can write it | Reaches |
| :- | :- | :- | :- |
| How this channel should behave: format, tone, when to respond | [**Channel memory**](/docs/claude-tag/users/memory) (say it and ask Claude to remember) | Anyone in the channel | This channel; the whole workspace only if Claude saves it as a workspace note from a public channel |
| Conventions and setup for one repository: file layout, PR labels, dependencies to install | **`CLAUDE.md`** at the repo root ([loaded when the repo is](/docs/claude-tag/admins/configure-github#what-loads-from-a-repository)) | Anyone with repo write | Any session that works in that repo, from any channel |
| Standing rules for this channel that outrank memory | The [**Configure** page](#configure-claude-for-a-channel), in the **Channel instructions** field | Channel members, unless an admin has [restricted it](/docs/claude-tag/admins/attach-to-scope#restrict-who-can-set-channel-instructions) | This channel |
| How to use a tool correctly, or follow a specific process, org-wide | [**A skill**](/docs/claude-tag/admins/skills-repo) in your org's plugin marketplace | An organization Owner adds it; anyone can ask Claude to open a PR proposing the change | Every workspace and channel it's added to |
| Standing rules across many channels | [**Workspace instructions** or **Slack instructions**](/docs/claude-tag/admins/attach-to-scope#add-custom-instructions) in Claude Tag admin settings | An organization Owner, or a [Claude Tag admin](/docs/claude-tag/admins/restrict-access#delegate-claude-tag-administration) for a workspace | Every channel in that workspace, or in all of Slack |

The first three are yours to write. You can still ask Claude to draft a skill change as a pull request for an admin to review:

```text wrap theme={null}
@Claude that worked. Open a PR to the skills repo so this query pattern is part of the Datadog skill.
```

See [the admin guide to a skills repository](/docs/claude-tag/admins/skills-repo) for what that setup gives you.

A `CLAUDE.md` carries setup as well as conventions. Sessions run in a sandbox with a standard set of preinstalled tools. If the repository needs more, such as a language runtime or a database client, put the install commands in `CLAUDE.md`, and Claude [runs them when its work needs them](/docs/claude-tag/admins/configure-github#install-project-dependencies).

A `CLAUDE.md` is guidance; a required status check is a gate. If a pull request must carry a label or pass a check, make that a repository rule rather than a memory note or a skill. The same goes for review: to require an approval from someone other than the person who asked Claude for the change, see [Require a second approval on Claude's pull requests](/docs/claude-tag/admins/configure-github#require-a-second-approval-on-claude%E2%80%99s-pull-requests).

### Configure Claude for a channel

The **Configure** link in the footer of any Claude reply in a channel opens a page where you tailor how Claude behaves in that channel. You can also send [`@Claude !configure`](/docs/claude-tag/users/commands#get-the-link-to-configure-a-channel) in the channel, and Claude replies with a link to the same page. The page is on claude.ai, so you need to be signed in to your Claude organization to edit it, and an admin can [restrict editing](/docs/claude-tag/admins/attach-to-scope#restrict-who-can-set-channel-instructions) so the page is read-only for members.

**How Claude participates** on that page controls whether Claude replies in the channel without an @-mention. See [Turn automatic replies on or off](/docs/claude-tag/users/when-claude-responds#turn-automatic-replies-on-or-off) for what the setting does and the other places you can change it.

Use the **Channel instructions** field on that page to write standing guidance Claude reads in every new session in the channel: the channel's purpose, its conventions, the tone replies should take, and anything Claude should do or avoid there. Channel instructions outrank channel memory and sit alongside any instructions an admin has set for the workspace or organization. Save the field and the change applies to new sessions started in the channel.

The page's **Tools and access** tab shows **Connections**, the services Claude can reach from this channel, along with any allowed domains. You can see those lists but not change them on this page. The same tab's **Plugins** card lists the channel's plugins, and you can add plugins there unless an admin has restricted editing to admins. If you've been made a [channel manager](/docs/claude-tag/admins/restrict-access#delegate-channel-setup-to-channel-managers) for the channel, the tab also has **Access bundles** and **GitHub repositories** cards you can edit.

## Keep thread count and review rate matched

Claude runs as many threads as you start. Your capacity to review them doesn't scale the same way, because every thread that needs your judgment routes through you serially. Three conventions keep the queue manageable:

* **One channel per project.** Threads and the project's working context stay in one place, and a glance at the channel shows the project's state.
* **Batch your reviews.** Several threads in one sitting costs less than the same number spread across the day, because each return is a context reload.
* **Mark closed threads.** React ✅ to anything you consider done, and tell your digest routine to skip them.

## Related resources

* [Use case library](/docs/claude-tag/users/use-cases): the full setups these habits make reliable
* [What Claude Tag remembers](/docs/claude-tag/users/memory): make corrections stick