# Use Claude Tag in a group DM
Source: https://claude.com/docs/claude-tag/users/group-dms

Add Claude to a Slack group DM to share a task with a few people. See whose access and billing apply, when Claude replies, and what differs from a channel.

A group DM is a Slack direct message among several people. Claude works in a group DM it has been added to, so a few people can share a task with Claude without creating a channel.

If Claude answers your mention with "Group DMs aren't supported yet. Try a channel or a 1:1 DM instead.", see [the causes of that reply](/docs/claude-tag/users/troubleshooting#group-dms-aren%E2%80%99t-supported-yet).

This page is for Slack members. It covers how to add Claude, what Claude can reach, when it replies, how to make it quieter, what differs from a channel, and what to do when Claude doesn't answer. If you administer Claude for your organization, see [the settings that apply to group DMs](/docs/claude-tag/admins/restrict-access#group-dms).

## Add Claude to a group DM

Add Claude as one of the people when you start the group DM. Then mention `@Claude` with your request.

```text wrap theme={null}
@Claude draft a rollout checklist for the pricing page change.
```

Claude replies in a thread under your message.

An admin decides [who can use Claude](/docs/claude-tag/admins/restrict-access#restrict-who-can-use-claude), and that choice covers group DMs as well as channels.

## Access and billing in a group DM

In a group DM, Claude acts with [its own service accounts](/docs/claude-tag/concepts/agent-identity). If you've connected a Claude account, a one-to-one DM with Claude runs on [your own account](/docs/claude-tag/concepts/agent-identity#direct-message-channels) instead.

* **Access.** Claude uses the connections, instructions, and repositories an admin set for the workspace and the organization. A connection an admin attached to one channel doesn't apply.
* **Billing.** The work bills to your organization, not to your seat.
* **Your own connectors.** Where [personal connectors in channels](/docs/claude-tag/concepts/personal-connectors) are on for your organization, Claude can use the connectors on your claude.ai account for a task you ask for, after you allow it. Only your own requests use them.

## When Claude replies in a group DM

In a group DM, Claude reads the top-level messages, including the ones that don't mention it.

* **You mention `@Claude` at the top level.** Claude replies in a thread under your message.
* **You reply in a thread that started with an `@Claude` mention.** Your reply reaches Claude without another mention.
* **You post at the top level without a mention.** Claude decides whether to reply.

## Make Claude quieter in a group DM

In a group DM, Claude reads the top-level messages that don't mention it and replies to some of them. You can have Claude reply in the group DM only when someone mentions it, or mute it in one thread.

### Quiet Claude in the whole group DM

Ask Claude to reply only when someone mentions it. The change applies to everyone in the group DM. To select **Confirm** on the card Claude posts, a person needs a connected Claude account in your organization and can't be a Slack guest.

Claude can't make the change in these cases:

* **Channel-only access.** A guest is in the group DM, and Claude runs there with [channel-only access](/docs/claude-tag/admins/restrict-access#how-channel-only-works).
* **Blocked member edits.** An admin set [**Channel member edits**](/docs/claude-tag/admins/attach-to-scope#restrict-who-can-set-channel-instructions) to **Block** for the workspace or the organization.

**1. Ask Claude**

Mention `@Claude` at the top level of the group DM and ask it to reply only to mentions.

```text wrap theme={null}
@Claude only reply here when someone mentions you.
```

Claude posts a card in the thread under your message, with **Confirm** and **Cancel** buttons.

**2. Confirm the change**

Select **Confirm** within 30 minutes. The card changes to a line that names the person who confirmed and says Claude now replies only when @mentioned.

After the change, Claude still answers a mention, and it still reads replies in a thread that started with an `@Claude` mention.

To have Claude reply without a mention again, mention `@Claude` and ask.

```text wrap theme={null}
@Claude go back to replying here without a mention.
```

Claude posts a new card. Select **Confirm** on that card.

### Quiet Claude in one thread of a group DM

In a thread that started with an `@Claude` mention, send [`@Claude !mute`](/docs/claude-tag/users/commands#mute-or-unmute-a-thread). `!mute` works on one thread at a time.

## Differences between a group DM and a channel

These parts of working with Claude differ between a group DM and a channel:

* **Settings.** A group DM has no [Configure page](/docs/claude-tag/users/good-habits#configure-claude-for-a-channel), so you can't give it its own instructions or connections.
* **Memory.** Claude keeps notes for the group DM and reads only those notes there. It doesn't read or add to the [workspace notes](/docs/claude-tag/users/memory#channel-and-workspace-memory).
* **Routines.** A [routine](/docs/claude-tag/users/proactivity) you set up in a group DM posts its output in that group DM only.
* **Other channels.** Claude can't post, reply, or react outside the group DM. [What Claude can do in other channels](/docs/claude-tag/concepts/how-it-works#what-claude-can-do-in-other-channels) covers what it can read.
* **Forking.** You can't [fork a thread](/docs/claude-tag/users/commands#fork-a-thread) from a group DM.

## When Claude doesn't answer in a group DM

When you mention `@Claude` at the top level of a group DM and Claude can't answer, you usually see one of these outcomes.

| What you see | Why Claude can't answer | What to do |
| :- | :- | :- |
| "Group DMs aren't supported yet. Try a channel or a 1:1 DM instead." | Who is in the group DM, or how Slack shares it, keeps Claude from answering | See [Group DMs aren't supported yet](/docs/claude-tag/users/troubleshooting#group-dms-aren%E2%80%99t-supported-yet) |
| "Your Claude admin has disabled sending direct messages to Claude." | An admin turned off direct messages, which covers group DMs too | Ask in a channel, or ask your admin about turning direct messages on |
| "Claude doesn't respond in channels that include guests." | The group DM includes a Slack guest, and your admin's guest setting keeps Claude from replying | Start a group DM without the guest, or ask your admin about the guest setting |
| "Claude is disabled in this channel." | An admin turned Claude off for the workspace | Ask your admin about turning Claude on for the workspace |
| "This workspace only lets people with a connected Claude account work with me." Only you can see this notice | An admin restricted who can use Claude | Connect your Claude account, then send your message again |
| No reply and no notice | Claude isn't in the group DM | Start a new group DM that includes Claude |
| No reply and no notice | Your workspace uses the [earlier Claude in Slack](/docs/claude-tag/admins/migrate-from-earlier) | Ask your admin to move your workspace to Claude Tag |

## Related resources

* [Get started with Claude Tag](/docs/claude-tag/users/getting-started): choose between a channel, a group DM, and a one-to-one DM
* [Control when Claude Tag responds](/docs/claude-tag/users/when-claude-responds): what makes Claude reply without an @-mention
* [How agent identity works](/docs/claude-tag/concepts/agent-identity): whose accounts Claude acts with in each place