# What Claude Tag remembers
Source: https://claude.com/docs/claude-tag/users/memory

Claude Tag memory belongs to the channel, not to you. See what each channel keeps, which notes are shared across the workspace, and how to check or correct them.

Claude keeps memory by channel. Each channel, public or private, has its own notes, and channel memory isn't organized by person. From a public channel Claude can also save workspace notes, which it reads in every channel in the workspace. In a one-to-one direct message, Claude keeps separate notes for its conversation with you; see [Channel and workspace memory](#channel-and-workspace-memory).

Memory accumulates three ways:

* **You tell Claude.** Say "remember for this channel: reports go out as tables" and it saves the instruction. To save details from a document, [attach the file](/docs/claude-tag/users/getting-started#files-you-attach) and name what to remember. Claude saves those details, not the file.
* **Claude saves facts on its own.** While working it keeps notes like decisions the channel made.
* **Claude can read past sessions.** Ask it to look back and it lists earlier sessions in the channel and reads their transcripts; it can't full-text search across them, so name a timeframe or topic.

## Channel and workspace memory

Claude keeps two kinds of notes in a workspace. Channel notes hold what applies to one channel, such as its conventions, who owns what, and decisions made there, and Claude reads them while working in that channel. Workspace notes hold what applies across the workspace, such as organization-wide conventions. Claude can add to the workspace notes from any public channel, and it reads them in every channel in the workspace, private channels included.

A convention Claude saved as a workspace note while working in #data-eng is available when you ask in #analytics. A note it kept for #data-eng itself stays in #data-eng's channel notes.

Reading and saving follow different rules depending on where Claude is working:

| Where Claude is working | Reads from | Saves to |
| :- | :- | :- |
| Public channel | That channel's notes and the workspace notes | That channel's notes, or the workspace notes for something that applies across the workspace |
| Private channel | That channel's notes, plus the workspace notes (read-only) | That channel's notes only |
| Group DM | That group DM's notes only | That group DM's notes only |

Other workspaces stay separate. One-to-one direct messages stay separate too. Claude keeps notes for each one-to-one direct-message conversation, stored with the workspace rather than with your Claude account. Those notes are deleted when an Owner [disconnects the workspace](/docs/claude-tag/admins/workspaces#revoke-a-pairing), not when you disconnect your own Claude account in Slack.

If a channel switches between public and private, its channel notes stay with the channel, and Claude keeps reading and adding to them there. Workspace notes Claude saved from the channel while it was public stay in the workspace notes. If those shouldn't stay shared, ask an Owner to delete them from the workspace's memory files in [Claude Tag admin settings](https://claude.ai/admin-settings/claude-tag).

When a public channel becomes private or a guest joins a channel, the limits on memory don't take effect immediately. They apply once Claude receives the change from Slack and finishes processing it. Until then, Claude can keep following the earlier rules.

> [!WARNING]
>
> In a [self-hosted environment](https://code.claude.com/docs/en/self-hosted-environments), sessions run on your organization's own runners. Shared containers leave behind session transcripts and Claude Tag memory, including memory from private channels and group DMs. A later session on the same container or disk can read and change them. To prevent this risk, Anthropic strongly recommends one fresh container or VM per session, as described in [Harden your deployment](https://code.claude.com/docs/en/self-hosted-environments-deploy#harden-your-deployment).

## Manage what Claude Tag remembers

Anyone in the channel can save, read, and correct memory by talking to Claude directly in the channel.

### Make an instruction stick

Claude decides what to save, so it may not keep something you said in passing. To make something permanent, say so explicitly:

```text wrap theme={null}
@Claude remember for this channel: changes go to acme/data-pipeline, never acme/website, and run the lint check before opening any pull request.
```

Keep saved instructions short. Long entries crowd out everything else; memory works best holding stable facts, not a running log of events.

For longer playbooks, put them in a repository Claude can read. The documents that onboard a person to your team work as context the same way. Link the runbook, style guide, or review checklist in the channel, or store them where it can read them, instead of re-describing their contents in memory.

### Check and correct what Claude Tag remembers

Ask Claude in the channel to list everything it has saved to memory.

```text wrap theme={null}
@Claude what do you remember about this channel?
```

If something is wrong or stale, tell it to update or forget the entry. Anyone in the channel can read and change channel memory.

Two habits keep memory useful over time:

* **After correcting an entry, have Claude record the fix.** "Update your memory for this channel so this doesn't happen again" turns a one-time fix into a standing one.
* **Prune what your work has outgrown.** Entries written weeks ago can describe a repository, owner, or convention that no longer exists. Ask Claude in the channel to review its memory and drop the entries that no longer apply. For ongoing upkeep, set up a [routine](/docs/claude-tag/users/proactivity) that repeats the review on a schedule; weekly works well.

An Owner in your Claude organization can view, edit, or delete the [memory files](/docs/claude-tag/admins/audit) of a workspace and its channels.

## Related resources

* [How Claude Tag works](/docs/claude-tag/concepts/how-it-works): the scope, channel, and thread model behind memory
* [Good habits](/docs/claude-tag/users/good-habits): habits that keep memory accurate