# Choose the model Claude Tag uses
Source: https://claude.com/docs/claude-tag/users/models

Ask Claude to switch models in a Slack thread, set a channel's default model, pick the model for your direct messages, or run a thread in fast mode. See which models you can use and how to confirm which one replied.

Every Claude Tag reply in Slack comes from one Claude model, and you choose which one by asking Claude for it in plain language, the same way you hand it any other task. The footer of each reply names the model that handled it, so you can confirm a switch took effect.

Model choice is part of Claude Tag, which is available on Team and Enterprise plans. It isn't available on individual plans (Free, Pro, Max, or Ultra) or for third-party deployments.

Which models you can ask for depends on your organization; see [which models you can use](#which-models-you-can-use).

## Switch the model in a thread

Tell Claude which model you want, in your own words, in the thread.

```text wrap theme={null}
@Claude switch to Claude Opus 5.5 for the rest of this thread.
```

To confirm the switch, check the reply footers. The reply that acknowledges the switch still names the previous model, because Claude writes it before the switch takes effect; the new model appears in the footer of the reply after it. If the session can't switch to the model you named, Claude says so in that same reply. Asking in a thread changes the model for that thread only. To change what new threads in the channel start on, set a [default model for the channel](#set-a-default-model-for-the-channel) instead.

The same request works in a one-to-one direct message, where it applies to that conversation only. In a group DM, the switch applies to the thread you ask in.

You can name a model family instead of a version, for example "use the latest Opus here". Claude switches to the newest model of that family your organization offers.

## Set a default model for the channel

To change what new threads in a channel start on, ask for the channel, not just the thread.

```text wrap theme={null}
@Claude use Sonnet for this thread, and make it the default model for this channel.
```

Claude sets the channel's default model. New threads in the channel start on it. If you asked for a family rather than a version, the default keeps following that family: when your organization gets a newer model in it, new threads start on the newer model without anyone changing the setting. A thread already underway switches to it at the next message anyone posts there, unless someone in that thread has already had Claude switch models. If an Owner or a [Claude Tag admin](/docs/claude-tag/admins/restrict-access#delegate-claude-tag-administration) has set **Channel member edits** to **Block** for the channel, Claude declines to set the channel default; ask for the thread alone instead.

An Owner sets the same default in Claude Tag admin settings for the whole organization or for one workspace or channel, and a Claude Tag admin can set it for a workspace or channel; see [choose the model for a scope](/docs/claude-tag/admins/customize#choose-the-model-for-a-scope).

## Choose the model for your direct messages

Open the Claude app's **Home** tab in Slack. When model selection is enabled for your organization, the tab includes a model selector for one-to-one direct messages. New direct message conversations you start with Claude use the model you pick there. The selector offers only the models your organization allows, and lists each model family as an option such as **Opus (latest)** ahead of the specific versions; with a family option, each new direct message conversation starts on the newest model of that family.

The selector doesn't change a conversation already underway. To change one of those, ask Claude to switch in that conversation.

## Run a thread in fast mode

Fast mode gives a thread faster output at a higher cost per token. It's the same [fast mode as in Claude Code](https://code.claude.com/docs/en/fast-mode), and that page lists the models that support it and what it costs. Use it where response time matters more than cost, such as a thread working a live alert.

Fast mode is available once an Owner [allows it for your organization](/docs/claude-tag/admins/customize#allow-fast-mode). To turn it on, send the [`!fast` command](/docs/claude-tag/users/commands#turn-fast-mode-on-or-off) in the thread.

```text wrap theme={null}
@Claude !fast
```

Claude confirms with a reply in the thread.

Fast mode runs on Opus models, so a thread on an Opus model stays on it. If the thread is on another model, such as Sonnet, Claude also switches it to the newest Opus model [you can use](#which-models-you-can-use), and the reply names that model. Replies speed up only if that Opus version supports fast mode.

Fast mode applies to the thread you turn it on in, and new threads start at standard speed. The thread goes back to standard speed in any of these cases:

* You send `@Claude !fast off`
* You ask Claude to [switch models](#switch-the-model-in-a-thread)
* The thread's session is replaced, for example when you [restart it](/docs/claude-tag/users/commands#restart-a-stuck-or-wrong-context-session)

After `!fast off`, a thread that Claude switched to Opus stays on Opus. To return to the earlier model, ask Claude to switch.

## Which models you can use

Anthropic manages the list of models on offer, and your organization's settings narrow it. The options include Opus and Sonnet models, drawn from the models your organization allows, and in channels that list applies regardless of your own account's model access. Every list you see in Slack, the direct message selector and the models Claude offers to switch to, is already filtered to that set.

To see the current list, ask in the thread.

```text wrap theme={null}
@Claude what models can I use here?
```

If you ask for a model that isn't on the list, Claude tells you it isn't available, and the thread stays on the model it was already using.

For how your organization's model settings apply in Slack, see [Models your organization allows](/docs/claude-tag/admins/customize#models-your-organization-allows).

## Related resources

* [Get started](/docs/claude-tag/users/getting-started): what else the reply footer links to
* [Commands](/docs/claude-tag/users/commands#turn-fast-mode-on-or-off): where `!fast` works and what Claude replies when it can't change the speed
* [Customize Claude Tag](/docs/claude-tag/admins/customize#choose-the-model-for-a-scope): how admins set a default model per workspace or channel, and how the organization's model policy applies