# Set up routines
Source: https://claude.com/docs/claude-tag/users/proactivity

Claude Tag runs routines you set up from a channel. See scheduled jobs, channel watching, pull request subscriptions, where results post, and how to pause them.

You can give Claude standing work from any channel it's in. This standing work is called a routine: a job that runs on a schedule, such as watching a channel, following a pull request, or posting status updates. You set a routine up in the channel where it should run, and it uses that channel's connections with the same permissions as a typed request.

## Set up standing work

### Scheduled jobs

Describe the schedule you want and the work Claude should do in one message:

```text wrap theme={null}
@Claude every weekday at 9am, read the open threads in this channel, check the tickets and pull requests linked in them, and post a one-line status per item. Skip anything with a ✅ reaction.
```

Name the output format in the job so recurring posts stay scannable.

You can schedule a job to run at most once an hour, and Claude declines a schedule that runs more often.

### Watch channels

Ask Claude to watch named channels and post here when something matches a topic:

```text wrap theme={null}
@Claude watch #product-announce, #eng-announce, and #design-announce. Once a day, post here if anything is relevant to user education. Skip days with nothing.
```

Naming both the channels and the topic is what keeps a watch useful. The watch can cover this channel too ("keep an eye on this channel and post a morning summary").

### Follow a pull request

Claude can subscribe to a single pull request and react when it updates. A subscription is the one way Claude reacts to GitHub events; it wakes on activity on that pull request, such as a comment, a failed check, or a merge. You can't set up a routine from Slack that fires on other repository events, such as every new pull request.

```text wrap theme={null}
@Claude subscribe to PR #482 in acme/data-pipeline. When CI finishes or a review lands, post here, and tag me if anything failed.
```

## Routine recipes

Each recipe below sets up a complete routine with one message. Adapt the channel names, repositories, and times to your own, and name the timezone in each message, since schedules run in UTC.

### Daily standup summary

Claude posts a morning rollup of open threads and anything waiting on someone, before the team starts the day.

```text wrap theme={null}
@Claude every weekday at 9am Pacific, post a summary of open threads in this channel and anything that looks like it's waiting on someone.
```

"Waiting on someone" makes the rollup surface actions, not just a recap; [Catch up](/docs/claude-tag/users/use-cases/catch-up) has the one-off version.

### Weekly channel digest

Claude posts one recap at the end of each week, so the channel has a single place to see what happened.

```text wrap theme={null}
@Claude every Friday at 3pm Eastern, post a digest of this week in this channel: what got decided, what's still open, and anything waiting on someone.
```

For an intake channel, the [Triage requests](/docs/claude-tag/users/use-cases/triage-requests) version of this rollup also sweeps posts that never tagged Claude.

### Watch a pull request until it merges

Claude subscribes to a single pull request and posts as it moves through CI, review, and merge.

```text wrap theme={null}
@Claude subscribe to PR #482 in acme/data-pipeline. Post here when CI finishes, a review lands, or it merges, and tag me if anything failed.
```

[Follow a pull request](#follow-a-pull-request) explains what the subscription reacts to.

### Alert investigation when a monitor fires

Claude checks the alerting dashboard on a schedule and posts a first pass at diagnosis for anything new, so the investigation is underway before anyone asks. This recipe needs a monitoring connection such as Datadog or PagerDuty; [Watch monitors and alerts](/docs/claude-tag/users/use-cases/watch-monitors) has the full setup.

```text wrap theme={null}
@Claude every two hours, check the alerting dashboard against its last state. For anything new, post when it started, what changed around then, and what to look at first.
```

The routine posts only when something changed, not on every check.

### Automatic triage for new requests

Claude answers, deduplicates, and routes requests as they arrive. This recipe is a standing role rather than a schedule; "remember for this channel" saves it to [channel memory](/docs/claude-tag/users/memory), so it applies to everyone's threads.

```text wrap theme={null}
@Claude remember for this channel: when someone tags you on a request, check whether it duplicates something already reported, answer it directly if the answer exists, and otherwise route it to the right owner with a one-line summary.
```

Pair it with a weekly rollup so untagged posts are still swept; [Triage requests](/docs/claude-tag/users/use-cases/triage-requests) has both messages.

## Where a routine posts its results

A routine you set up from inside a thread usually reports back in that thread each time it runs. To keep the results in the thread, ask Claude to report back there when you set the routine up.

If a routine's results start posting at the channel's top level instead, disable the routine and set it up again from the thread where you want them.

For a routine you set up at the channel's top level, Claude usually announces each run in a short top-level message and does the work in the thread under it. To follow up on any routine post, mention `@Claude` in a reply under it.

## Manage standing work

Anyone in the channel can manage its standing work:

* **List.** Ask "what routines do you have set up in this channel?", or send [`@Claude !scheduled`](/docs/claude-tag/users/commands#list-the-routines-in-a-channel). When you ask in plain language from inside a thread, Claude lists that thread's own routines first and may leave out the rest of the channel's; ask for "every routine in this channel" to get them all, or use `!scheduled`, which lists the channel's routines wherever you send it. Add a channel mention or its ID, as in `@Claude !scheduled #other-channel`, to list another channel's routines; pick the channel from Slack's autocomplete so it lands as a real mention, since a typed name on its own isn't accepted.
* **Reschedule, pause, or stop a routine.** Name the routine and the change, as in "disable the Friday rollup" or "move the standup summary to 10am Pacific"
* **Change what a routine does.** Ask Claude to stop the routine, then set up a replacement from the channel where the results should post.

Standing work is visible to the channel: jobs post into the channel they belong to, or into another public channel you name that Claude has been added to. A channel's routines keep running if their creator leaves the channel, is removed from your Claude organization, or has their Slack account deactivated, and anyone still in the channel can disable them. Routines a person set up in a one-to-one direct message with Claude belong to that person's account and are turned off when the person is removed from your Claude organization.

A few boundaries apply:

* A job runs with the channel's connections, the same as an interactive request.
* Claude can post a job's output into another public channel in the same workspace only if the job's own channel is public and Claude has been added to the target channel. It labels the message with the channel it came from.
* A routine you set up in a [group DM](/docs/claude-tag/users/group-dms) posts its output in that group DM only.
* Claude doesn't post a channel job's output into a different channel that's private or externally shared, or into a DM or group DM, and doesn't message people directly. Claude does send a completion or failure notice to whoever set up the routine, when that person's Slack account is connected to their Claude account.
* Schedules run in UTC. Name the timezone when you set a schedule, as in "every weekday at 9am Pacific". With no timezone in your message, Claude uses the one on your Slack profile. To confirm the time Claude set, send [`@Claude !scheduled`](/docs/claude-tag/users/commands#list-the-routines-in-a-channel), which lists schedules in UTC.
* A routine runs at a fixed UTC time, so each daylight saving change shifts its local time by an hour, in the same direction the clocks move. A routine running at 9am Pacific moves to 10am after the clocks go forward, or to 8am after they go back. Ask Claude to reschedule the routine to the local time you want.
* A scheduled job that touches a github.com repository uses the same GitHub connection your admin set up for interactive work. See [Configure GitHub access](/docs/claude-tag/admins/configure-github#scheduled-work-uses-the-same-connection).

## Related resources

* [Use case library](/docs/claude-tag/users/use-cases): every entry has a proactive form to copy
* [Prompt library](/docs/claude-tag/users/prompt-library#manage-routines): prompts to create, audit, and stop routines
* [Good habits](/docs/claude-tag/users/good-habits): write schedules that keep working