# Prompt library
Source: https://claude.com/docs/claude-tag/users/prompt-library

Copy-paste prompts for Claude Tag in Slack, each with why it works. See first messages, handoffs, channel rules, memory checks, routines, fan-out, and steering.

These prompts are ready to copy, paste, and adapt: swap in your own channel names, services, and repositories. Each comes with the reason it works, so you can keep the mechanism when you change the words.

## First messages in a new channel

Ask what Claude can access from this channel:

```text wrap theme={null}
@Claude what can you access from this channel?
```

**Why it works**: what Claude can do differs per channel, and without this grounding Claude may suggest tasks it can't do here.

Get a personalized starting point:

```text wrap theme={null}
@Claude learn what you can about my role from this workspace, then tell me three tasks you could take off my plate this week.
```

**Why it works**: it's a discovery task with a bounded output. By asking for three tasks, you get a list you can judge in ten seconds and reuse as a menu of next tasks.

Start with a low-stakes task:

```text wrap theme={null}
@Claude catch me up on this channel since Monday.
```

**Why it works**: you bound the task with "since Monday", and you can grade the result yourself because you were there.

## Forward a message as a task

To turn an existing Slack message into a task, for example a bug report or a request someone posted, forward it to a channel Claude is in. In the message you attach when forwarding, name the deliverable and say what Claude should do if it isn't possible. Claude reads the forwarded message, so you don't need to retype its contents.

```text wrap theme={null}
@Claude investigate this. If it's something we can fix, open a draft PR; if not, post who owns it and why it's theirs.
```

**Why it works**: by giving Claude both branches, you get a useful result whether or not a fix is possible.

To hand over a discussion too long to forward, paste the thread's link instead:

```text wrap theme={null}
@Claude read the thread linked below and take over the fix it describes. Post your plan here before changing anything.
```

**Why it works**: Claude works in the thread where you pasted the link, not in the thread you linked, so it uses this channel's connections and this channel can see the result. By asking Claude to post its plan first, you can redirect it before it starts. To read a linked thread in a public channel, Claude must be a member of that channel, and it can read a private channel's threads [only from inside that channel](/docs/claude-tag/users/good-habits#pick-the-right-surface). If Claude says it can't read the link, `/invite @Claude` in the linked public channel, or forward the messages instead.

## Shape how the channel works

Use the prompts below to set channel-wide behavior that applies to every thread, not just yours.

```text wrap theme={null}
@Claude remember for this channel: keep replies short, and always include a link to the source.
```

**Why it works**: you're explicitly telling Claude to save the rule. Claude usually doesn't keep preferences you mention in passing.

```text wrap theme={null}
@Claude stay quiet in this channel unless tagged.
```

**Why it works**: you're stating standing channel behavior, so Claude applies it beyond the current conversation.

```text wrap theme={null}
@Claude remember for this channel: treat every top-level post as a task and pick it up without waiting for a mention.
```

**Why it works**: Claude already [picks up untagged posts when it judges a reply is warranted](/docs/claude-tag/users/when-claude-responds), and it weighs this channel-memory rule in that judgment, so teammates don't have to remember to tag Claude on posts with a concrete ask. If you don't specify a need, or if a teammate has already claimed the task, Claude may not respond to the message. In [a channel Claude has stopped reading](/docs/claude-tag/users/when-claude-responds#when-claude-stops-reading-a-channel), mention `@Claude` so that it replies and starts reading the channel again.

## Check and correct memory

```text wrap theme={null}
@Claude what do you remember about this channel?
```

**Why it works**: Claude decides what to save, so ask to see what it kept.

```text wrap theme={null}
@Claude that's outdated — forget the entry about the old project name.
```

**Why it works**: you name the specific entry, so Claude doesn't have to guess what's stale the way it does with "clean up your memory".

```text wrap theme={null}
@Claude update your memory for this channel so this doesn't happen again.
```

**Why it works**: when you correct Claude in a thread, you fix that thread only. With this message, Claude saves the correction and applies it in everyone's future threads.

## Manage routines

Create, audit, and stop the scheduled jobs Claude runs in this channel. For paste-ready schedules by scenario, like a daily standup summary or a weekly digest, see [Routine recipes](/docs/claude-tag/users/proactivity#routine-recipes).

```text wrap theme={null}
@Claude every Friday at 3pm, post a summary of this week's requests: how many, top themes, and anything still unrouted.
```

**Why it works**: you name the schedule and the post's contents, so every week Claude posts the same shape and you can compare to last week. By asking for anything still unrouted, you get a sweep for dropped requests, not just a recap.

```text wrap theme={null}
@Claude what routines do you have set up in this channel?
```

**Why it works**: schedules are channel state, and someone else may have set them up. Check what exists before you create a duplicate digest. When you ask in plain language from inside a thread, Claude lists that thread's routines first and may leave out the rest of the channel's, so send `@Claude !scheduled` there instead.

```text wrap theme={null}
@Claude disable the daily digest job.
```

**Why it works**: you name which job. Any channel member can disable a scheduled job; you don't need to find an admin to stop a noisy routine.

## Fan out work across threads

Give Claude a list of independent tasks in a channel thread, and ask it to open one thread per task. Claude posts a top-level message for each task in the same channel, works in the replies under it, and replies in the thread where you asked with a link to each new thread.

```text wrap theme={null}
@Claude for each of these issues, start a new thread in this channel and fix it there. Open a draft PR in each, and post the links here when the threads are up.
```

**Why it works**: each new thread [runs its own session](/docs/claude-tag/users/good-habits#start-a-new-thread-for-a-new-task) in its own sandbox, so the tasks run at the same time and you can review each one on its own. To continue one existing discussion in a new thread instead, use [`!fork`](/docs/claude-tag/users/commands#fork-a-thread).

## Steer work mid-thread

Reply in the same thread; once Claude is working there, you don't need to @-mention it again.

```text wrap theme={null}
Status check — what's done and what's left?
```

**Why it works**: you're replying into the session that's running the task, with full context. If you ask in a new thread instead, Claude starts a second session that knows nothing about the first.

```text wrap theme={null}
Change of plan: target the staging config instead, and post the diff here before applying anything.
```

**Why it works**: when you redirect in the thread, Claude keeps everything the session has already learned. By asking for the diff first, you and the channel can review the change before Claude applies it.

```text wrap theme={null}
Post the draft to the thread, or commit and push what you have, then keep going.
```

**Why it works**: the thread is durable but [the isolated workspace behind it isn't](/docs/claude-tag/concepts/how-it-works#what-survives-between-replies). Anything Claude posts to the thread or pushes to a branch survives idle recycling; files that exist only in that workspace don't.

## Task starters, by shape

Each entry in the use case library gets one starter here; the linked page has the full setup and the reasoning behind its prompts.

| To do this | Paste this |
| :- | :- |
| [Triage requests](/docs/claude-tag/users/use-cases/triage-requests) | "remember for this channel: when someone tags you on a request, check whether it duplicates something already reported, answer it directly if the answer exists, and otherwise route it to the right owner with a one-line summary. Track recurring themes." |
| [Catch up](/docs/claude-tag/users/use-cases/catch-up) | "what got decided in this thread, and what's still open?" |
| [Create an artifact](/docs/claude-tag/users/use-cases/create-artifacts) | "turn this thread into a one-page decision doc" |
| [Track a project](/docs/claude-tag/users/use-cases/track-projects) | "where are we on the migration? What's blocked and on whom?" |
| [Answer a data question](/docs/claude-tag/users/use-cases/answer-data-questions) | "show signup growth by week, and explain the dips discussed above" |
| [Find an answer in the docs](/docs/claude-tag/users/use-cases/find-answers) | "what's our policy on data retention, and which doc says so?" |
| [Pull deal state](/docs/claude-tag/users/use-cases/pull-deal-state) | "what's the state of the Acme renewal?" |
| [Watch monitors](/docs/claude-tag/users/use-cases/watch-monitors) | "every morning at 7, check the dashboards and post one line per service" |
| [Fix a bug](/docs/claude-tag/users/use-cases/fix-bugs) | "in acme/data-pipeline, reproduce the bug in this thread, fix it, and open a draft PR" |

## Related resources

* [Use case library](/docs/claude-tag/users/use-cases): the full setup behind each starter
* [Good habits](/docs/claude-tag/users/good-habits): the habits these prompts are built from
* [Getting started](/docs/claude-tag/users/getting-started): the basics, if you haven't sent a first message yet