# Troubleshoot Claude Tag in channels and DMs
Source: https://claude.com/docs/claude-tag/users/troubleshooting

Fixes for common Claude Tag problems in Slack. See no reply after a reaction, queued or failed sessions, lost work, missing connections, blocked links and websites, and DM or account errors.

When something goes wrong mid-conversation, the cause is usually one of a small set. Each entry below has the same three parts: what you see, what it means, and how to resolve it. For setup and credential errors, see the [admin troubleshooting page](/docs/claude-tag/admins/troubleshooting).

Many fixes end with something to send your admin. On this page that means whoever manages your organization's Claude account at claude.ai, and it's often not the same person as your Slack administrator. If you don't know who that is, ask whoever set Claude up in your workspace.

## No response or silence

### Mentioning @Claude does nothing at all

**What you see**

`@Claude` gets no reaction and no reply.

**What it means**

Total silence has several possible causes, from the app not being installed to the channel being turned off, and the checks below separate them.

**How to resolve**

Work through these in order. Each step says what success looks like and where to go if it fails.

1. **Is the Claude app installed in this workspace?** Start typing `@Claude` in any channel. **Works**: Slack autocompletes to a Claude app with an app badge; if more than one Claude app appears, check with your admin which one to use. **Fails**: nothing autocompletes, or only a person named Claude appears. The app isn't installed; this needs your admin (send them the [setup overview](/docs/claude-tag/admins/setup-overview)).
2. **Is Claude in this channel?** Type `/invite @Claude` in the channel's message box, not in a thread reply. Slack rejects `/invite` inside threads ("/invite is not supported in threads. Sorry!"). **Works**: Slack posts "Claude was added to #channel" (or "is already in this channel"). Mention it again. **Fails**: Slack says you can't add apps to this channel (a Slack Connect or guest-restricted channel); try an internal channel instead. If Slack says "You don't have permission to invite people to this channel", the channel or workspace limits who can add people. In Slack, open **Channel details** → **Agents & apps** (called **Integrations** in some Slack versions), select **Add**, and pick **Claude**. Or ask someone who can add people to the channel to add Claude.
3. **Is Claude Tag turned on for this channel?** Mention it again now that it's invited. **Works**: it reacts and replies. **Fails**: Claude replies in one of these ways, and each needs your admin:
   * **A notice that starts "Claude isn't on in this channel yet"**: your admin hasn't finished setting up Claude Tag. Send them [Launch Claude Tag](/docs/claude-tag/admins/setup-overview#launch-claude-tag).
   * **A notice that starts "Claude is off in channels shared across your Slack workspaces"**: Send them [Claude is disabled in this channel](/docs/claude-tag/admins/troubleshooting#claude-is-disabled-in-this-channel).
   * **A notice that says "Claude is disabled in this channel"**: Claude Tag is turned off for the channel, its workspace, or the organization. Send them [Claude is disabled in this channel](/docs/claude-tag/admins/troubleshooting#claude-is-disabled-in-this-channel).
   * **A notice that the legacy Claude in Slack bot is retired**: the channel still uses the **Legacy (disabled)** version. Send them [The legacy Claude in Slack bot is retired](/docs/claude-tag/admins/troubleshooting#the-legacy-claude-in-slack-bot-is-retired-effective-october-5-2026).

If `@Claude` still gets no reaction and no reply after all three, send the [admin entries for a silent workspace](/docs/claude-tag/admins/troubleshooting#nothing-responds) to an admin. For silence in one channel, send them to your Claude admin. For silence across a whole workspace or a whole Enterprise Grid, send them to whoever administers Slack for you, because the fix usually needs a Slack admin.

### Claude replies to me but not to a teammate

**What you see**

Claude answers your mentions in a channel, and a teammate's mentions in the same channel get silence or a refusal.

**What it means**

Mentioning Claude in a channel doesn't require the sender to have a Claude account or seat, so by default anyone in the workspace can use it. Your organization can restrict that with the [member access setting](/docs/claude-tag/admins/restrict-access#restrict-who-can-use-claude), in which case members outside the restriction are declined.

**How to resolve**

Have the teammate mention `@Claude` themselves and report the exact text of any reply; the reply is the diagnosis.

* No reaction and no reply at all: unusual when it works for you in the same channel; send your admin the exact channel and person.
* A message about guests: see [the guest entry below](#claude-doesn%E2%80%99t-respond-in-channels-that-include-guests).
* A message about permissions or access: your organization restricts who can use Claude; send your admin [the member access setting](/docs/claude-tag/admins/restrict-access#restrict-who-can-use-claude).

### Claude reacted or started thinking, then never replied

**What you see**

Claude added a reaction to your message, or a working indicator appeared under the thread (in a DM, an "is thinking…" line), but no reply arrived.

**What it means**

A reaction or a working indicator without a reply usually means Claude is still working, not that your message was dropped.

**How to resolve**

1. Send [`@Claude !status`](/docs/claude-tag/users/commands#check-whether-claude-is-still-working) in the same thread. Claude tells you, in a note only you can see, whether it's still working and for how long, without interrupting the work. If the note says Claude got disconnected, @-mention Claude in the thread and it picks up where it left off, with no restart needed.
2. If the silence has stretched well past what the task should need, send [`@Claude !restart`](/docs/claude-tag/users/commands#restart-a-stuck-or-wrong-context-session) in the thread; it archives the session and starts a fresh one that still reads the thread. Starting a new thread and restating the request also works.

> [!WARNING]
>
> Restarting abandons whatever the session was midway through, and there's no way to resume it. A silent session may still be working through a long task, so treat `!restart` as a last resort.

### Claude says my session is queued or failed to start

**What you see**

Claude posts in the thread:

> Still waiting for available capacity — your request is queued and will start automatically. Replies in this thread are picked up automatically.

Or, if the session never started:

> Session failed to start: the session container never connected — please try again

**What it means**

The first message means the session was created and is waiting for capacity to run it. The session normally starts on its own within a few minutes. If your organization runs Claude's sessions on its own infrastructure, the wait lasts until that infrastructure starts the session.

The second message means the session didn't start at all. The failure is usually temporary.

**How to resolve**

* For the capacity message, wait a few minutes. To add context while waiting, @-mention Claude in the same thread rather than starting a new one. A new thread only queues a second session behind the first. If Claude still hasn't started after several more minutes, send your admin [Still waiting for available capacity](/docs/claude-tag/admins/troubleshooting#still-waiting-for-available-capacity).
* For the failed-start message, mention Claude in the same thread to retry. If the session fails to start again, ask an admin.

### Claude didn't react to a message I edited

**What you see**

You edited a sent message to add `@Claude`, and nothing happened.

**What it means**

Editing a sent message to add a mention doesn't trigger a response; Claude only picks up mentions from new messages.

**How to resolve**

Send a new message with the mention included.

### Claude is silent in a channel shared with another company

**What you see**

A mention in a Slack Connect channel, one shared with another company, gets no answer and no notice, gets a reply only you can see, or gets a notice saying the thread's earlier session can't continue.

**What it means**

Find what you saw in this list:

* **No answer and no notice.** By default, Claude is off in Slack Connect channels and posts no notice there. An Owner or a Claude Tag admin can [turn Claude on for Slack Connect channels](/docs/claude-tag/admins/restrict-access#slack-connect-channels). If your admin has turned Claude on and it still doesn't answer, your admin can check the cases listed there.
* **A reply only you can see.** If Claude's reply starts "This is a shared Slack Connect channel, and here I only act on requests from people in the host organization with a connected Claude account", the company that set up Claude in this channel has limited it to its own members.
* **A notice about the thread's earlier session.** The notice "This channel is now shared with another organization through Slack Connect, so this thread's earlier session can't continue here" means Claude was working in this thread before the channel was shared. Mention `@Claude` in a new thread.

A channel shared across workspaces inside your Enterprise Grid is different. When every workspace in the channel belongs to your one Claude organization and an admin hasn't turned Claude off for these channels, Claude answers, but with only your organization's default access and settings, so a repository or an instruction set up for that channel doesn't apply. A notice in the thread points this out from time to time. If an admin has turned it off, you can see "Claude is off in channels shared across your Slack workspaces" instead of an answer. When the workspaces are connected to different Claude organizations, you see "This channel is shared among several Claude workspaces, so Claude cannot respond here" instead of an answer.

Where guest access is restricted, you may first see "This channel is shared across multiple workspaces, and Claude can't verify whether it includes guests, so Claude can't respond here."

Each of these Enterprise Grid messages means the channel spans more than one workspace. The [admin entries on these messages](/docs/claude-tag/admins/troubleshooting#this-channel-is-shared-across-multiple-workspaces) explain what causes each one and what an admin can change.

**How to resolve**

Move the conversation to an internal channel that belongs to a single workspace, or to a DM, and mention Claude there. For a Slack Connect channel, you can also ask your admin to [turn Claude on there](/docs/claude-tag/admins/restrict-access#slack-connect-channels).

If a notice only you can see starts "Claude can't work with you in this conversation: it couldn't confirm", ask your admin instead to check the [causes of that notice](/docs/claude-tag/admins/troubleshooting#claude-can%E2%80%99t-work-with-you-in-this-conversation).

### Couldn't check this channel just now

**What you see**

Claude replies in the channel:

> Couldn't check this channel just now. Please try again in a moment.

**What it means**

When your organization restricts Claude in channels that include guests (the default), Claude checks each channel for guests before replying. That check briefly failed, so Claude declined this reply rather than guess.

**How to resolve**

Mention Claude again; the check usually passes on retry. If the same channel hits this repeatedly, send your admin [the admin entry on this message](/docs/claude-tag/admins/troubleshooting#couldn%E2%80%99t-check-this-channel-just-now).

### Claude doesn't respond in channels that include guests

**What you see**

Claude replies in the channel:

> Claude doesn't respond in channels that include guests. You can remove the guests from this channel (Channel details -> Members -> filter by "guests"), or a claude.ai organization owner can allow it in Claude Tag settings under Advanced -> "Allow Claude to work in channels with guests".

**What it means**

The channel includes at least one Slack guest account, and your organization restricts Claude in channels that include guests (the default).

**How to resolve**

Any of these fixes works:

* Remove the guests from the channel. In Slack, open **Channel details** → **Members** and filter by "guests"; guests show a **guest** badge on their Slack profile.
* Move the conversation to a channel with no guests.
* Ask a claude.ai organization owner to change the guest setting for this channel, and send them [the guest access setting](/docs/claude-tag/admins/restrict-access#restrict-guest-channels). They can let Claude reply with only the channel's own setup, or with full access. If you don't know who your organization's owners are, ask whoever set Claude up in your workspace.

The guest access setting restores replies, not workspace search. Claude can't search the workspace from a channel that includes guests, even when it's allowed to respond there. Removing the guests or moving the conversation to a channel with no guests restores search as well.

If the fix worked, a mention in the channel gets a reply.

## Too many or wrong responses

### Claude gave me a confident but wrong answer

**What you see**

Claude answered with certainty, and the answer is wrong or incomplete.

**What it means**

Claude can be wrong, including when it sounds certain. The most common wrong answer in Slack is an incomplete one, where Claude queried one source or one date range and reported the result as if it were the whole picture.

**How to resolve**

Before you share or act on a result, check the source links it posted, and ask it to show its work ("which channels did you search?" or "show me the query you ran"). If the answer is wrong, say so in the same thread with the correct answer; correcting it there is also how you steer the next attempt.

For numbers and facts that matter, the [definition-of-done habit](/docs/claude-tag/users/good-habits#give-every-task-a-definition-of-done) helps. Make "include the source for every figure" or "show me the query" part of the ask.

### Claude replies to every message in a thread

**What you see**

Claude answers messages in the thread that weren't addressed to it.

**What it means**

Once Claude is mentioned in a thread, it follows the whole conversation there and may reply to messages that weren't addressed to it.

**How to resolve**

Reply in the thread with an instruction such as "only respond when I @-mention you"; Claude follows that instruction for the rest of the thread.

### Claude replies in a channel without an @-mention

**What you see**

Someone posts a top-level message in the channel without mentioning Claude, and Claude replies to it in a thread.

**What it means**

The channel's [**How Claude participates**](/docs/claude-tag/users/when-claude-responds#turn-automatic-replies-on-or-off) setting lets Claude reply without an @-mention. **Respond automatically** is the default.

In a channel where someone has [told Claude which kinds of untagged messages to answer](/docs/claude-tag/users/when-claude-responds#what-claude-does-with-a-channel-message), it answers those kinds as well.

**How to resolve**

Set **How Claude participates** to **Only when @-mentioned** in the channel where the replies are appearing.

Post `@Claude only respond in this channel when someone @-mentions you` at the channel's top level, not in a thread. Claude confirms the change, which applies to the whole channel rather than to you alone.

If Claude doesn't confirm the change, use the channel's Configure page:

1. Open the **Configure** link in the footer of any Claude reply in the channel.
2. Turn off the **Respond automatically** toggle.
3. Click **Save**.

If the Configure page says an admin has locked the channel's settings, ask an admin to [turn automatic replies off](/docs/claude-tag/users/when-claude-responds#turn-automatic-replies-on-or-off) for the channel.

To quiet a thread Claude has already posted in, reply in it with an instruction such as "only respond when I @-mention you".

### I want to take back something I sent

**What you see**

You edited or deleted a message, and Claude still acts on the original.

**What it means**

Claude has already read the original. An edit reaches it as a new update in the thread, so it may or may not act on the change, and it never undoes work already in progress. A deleted reply doesn't reach Claude at all. If you delete the thread's first message instead, Claude stops working in that thread and the session closes.

**How to resolve**

Say so in a new reply ("ignore that, do X instead"), or start a fresh thread for a clean session.

### I want Claude to remove a message it posted

**What you see**

Claude posted a message in a conversation you're in, and you want it removed.

**What it means**

Claude can delete only messages that the conversation's current [session](/docs/claude-tag/concepts/glossary#session) posted, so it can't delete your messages, anyone else's, or a message it posted before that session started.

**How to resolve**

Ask in the thread where Claude posted the message ("`@Claude` delete that reply"). Claude deletes a message only when someone in the conversation explicitly asks it to.

Deleting a message this way has the following effects:

* The deletion is permanent.
* When the deleted message started a thread that has replies, Slack keeps the replies.
* Deleting the message from Slack doesn't remove it from the session's transcript. See [What Anthropic stores](/docs/claude-tag/concepts/data-lifecycle#what-anthropic-stores).

### This conversation is too long for me to process

**What you see**

Claude posts in the thread:

> This conversation is too long for me to process and I couldn't finish this turn — please start a new thread to continue.

In a DM it ends with "Click *New Chat* in the top right to start a fresh session" instead.

**What it means**

The thread has grown past what one session can hold, and it stays too long forever; retrying there can't work.

**How to resolve**

Start a new thread. You can paste a summary of where the previous one left off.

## Claude stopped mid-task

The messages in this section mean a session started and then stopped partway through. For most of them the work is still there, and the same thread picks up where it stopped. For a disconnect, work that existed only on the machine running the session can be lost. Each entry says whether anything needs redoing.

### I hit repeated API server errors

**What you see**

Claude posts in the thread:

> I hit repeated API server errors. I'll retry automatically in about 2 minutes — no need to do anything. Mention me to retry sooner.

The related messages that start "Claude is over capacity right now" and "I hit API rate limits" behave the same way. The wait Claude names grows with each retry.

If the retries run out, or the session isn't a thread session, the message ends "and stopped after retrying. Mention me to continue." instead. "The API request timed out and I stopped after retrying. Mention me to continue." and "An API server error cut my last response short, so it may be incomplete. Mention me to continue." always take that form.

**What it means**

The API serving the session returned repeated errors. The work isn't lost. When the message says Claude will retry automatically, the same conversation wakes again on its own, up to three times; a newer message from you in the thread cancels the pending retry.

**How to resolve**

Nothing, when the message says Claude will retry automatically; wait for it. Mention Claude in the same thread to retry sooner, or when the message asks you to.

### I hit API rate limits

**What you see**

Claude posts in the thread:

> I hit API rate limits. I'll retry automatically in about 2 minutes — no need to do anything. Mention me to retry sooner.

When the retries run out, the message is "I hit API rate limits and stopped after retrying. Wait a moment, then mention me to continue."

**What it means**

The Claude API rate-limited your organization's traffic partway through the turn. The work isn't lost. Rate limits are about momentary request rate, not accumulated usage: a single task makes many API requests in short bursts, so this can appear on an organization's very first request. It isn't the channel spend limit, and it doesn't mean anything is misconfigured.

**How to resolve**

Wait for the automatic retry, or wait a moment and mention Claude in the same thread; it picks up where it stopped. If it recurs constantly across channels, the organization's sustained traffic is above its rate limits; an admin can stagger heavy use or contact their account team about limits.

If your message mentions a spend limit instead, that's a different problem; see [You've reached a Claude Tag spend limit](#you%E2%80%99ve-reached-a-claude-tag-spend-limit).

### This request needs usage credits that aren't available

**What you see**

Claude posts in the thread:

> This request needs usage credits that aren't available and I couldn't finish this turn. Enable or purchase usage credits in claude.ai, then mention me to retry.

**What it means**

Your organization's usage credit balance can't cover the request, so the turn stopped. The session is still there.

**How to resolve**

An admin enables or purchases usage credits in claude.ai for your organization. Once that's done, mention Claude in the same thread to retry (adding credits doesn't restart the work on its own). The retry continues with the thread's conversation and context. [What survives between replies](/docs/claude-tag/concepts/how-it-works#what-survives-between-replies) covers what else carries over.

### Claude couldn't clone a repository for this session

**What you see**

Claude posts in the thread:

> Claude couldn't clone a repository for this session. This can be temporary (for example a GitHub rate limit) — mention Claude in this thread to retry in a few minutes. If it keeps happening, this session may lack access to a repository it needs, or its credentials or integration may need to be reconnected.

**What it means**

The clone failed when the session started. A one-off failure is transient; the same repository failing every time usually means it isn't granted for this channel, or the connection it depends on needs to be reconnected.

**How to resolve**

Wait a few minutes, then mention Claude in the same thread to retry. If the same repository fails every time, send your admin [the GitHub access entry](/docs/claude-tag/admins/troubleshooting#github-doesn%E2%80%99t-work-in-this-channel).

### I got disconnected partway through

**What you see**

In the thread, Claude posts a message that begins "I got disconnected partway through and may not have finished" or "I lost my connection". The rest of the message either says that Claude is recovering on its own and how long to wait before mentioning it, or asks you to mention it so it can start again.

A disconnect message appears in a thread where you're working with Claude, including a direct-message thread; Claude doesn't post one in a channel it's only watching or from a routine.

If the machine running the session comes back, Claude removes the disconnect message from the thread, and there's nothing for you to do. If Claude restarts on a fresh machine instead, it edits the disconnect message to:

> I've restarted on a fresh machine. Uncommitted changes from before the restart may not have carried over, so I'll re-check my work before continuing. No need to mention me.

**What it means**

The machine running this thread's session, the sandbox Claude works in, stopped partway through a turn, so the step Claude was on may not have finished. The thread's conversation is intact, and so is work Claude pushed to a branch, opened as a pull request, or posted into the thread. Files and drafts that existed only on the machine that stopped may not carry over to a fresh one. The entry [Claude lost work it created earlier](#claude-lost-work-it-created-earlier) describes the same kind of loss.

**How to resolve**

If the message says how long to wait, wait that long. If Claude hasn't posted in the thread by then, or if the message asks you to mention Claude, mention `@Claude` in the same thread. Claude runs the interrupted step again, so check the files and drafts from before the disconnect and ask Claude to redo anything that's missing.

If the message says there's no need to mention Claude, wait for Claude to post in the thread. Claude re-checks its earlier work, then continues.

If a disconnect message comes back after you mention Claude, the problem hasn't cleared yet. Wait a few minutes, then mention Claude in the thread again.

### Something went wrong and I couldn't finish this turn

**What you see**

Claude posts in the thread:

> Something went wrong and I couldn't finish this turn. Mention me to retry.

The related message "The API rejected the request as invalid, so I couldn't finish this turn. Mention me to retry." behaves the same way.

**What it means**

This is the catch-all for a turn that stopped mid-task. The error didn't match any of the more specific messages in this section, so the cause varies. If the message says "Something went wrong starting a session. Try again in a moment." instead, the session never started; the retry is the same either way.

**How to resolve**

Mention Claude in the same thread to retry; it picks up where it stopped. If the message repeats on every retry, [give feedback](https://support.claude.com) from the thread where it happened.

## Lost or stale work

### Claude lost work it created earlier

**What you see**

Claude can't find files or drafts it made earlier in the thread.

**What it means**

The isolated workspace where Claude works on a thread is recycled after a period of inactivity. Work that was pushed to a branch, opened as a pull request, or posted into the thread survives. Files that existed only inside that workspace don't, and Claude will need to recreate them.

**How to resolve**

Ask Claude to recreate the file, and for long-running work, ask it to commit and push early, or to post drafts into the thread as it goes, so nothing lives only in that workspace. The [definition-of-done habit](/docs/claude-tag/users/good-habits#give-every-task-a-definition-of-done) helps here. Make "push the branch" or "post the file" part of the task.

### My old thread stopped working, but new threads are fine

**What you see**

A thread created a while ago fails the same way on every retry, while new threads work.

**What it means**

A thread keeps the skills, plugins, and custom instructions it started with, so a thread created weeks ago can fall out of step with your organization's current setup, even though new threads work. Retrying in the same thread will usually keep failing the same way.

**How to resolve**

Send [`@Claude !restart`](/docs/claude-tag/users/commands#restart-a-stuck-or-wrong-context-session) in the thread. It archives the stuck session and starts a fresh one with your organization's current configuration, and the fresh session still reads the thread.

Starting a new thread and restating your request also works; paste a link to the old thread so Claude picks up the context.

### Claude picked the wrong repository

**What you see**

Claude started working in a repository you didn't mean.

**What it means**

The request didn't name a repository, so Claude picked one from the channel's grants.

**How to resolve**

Start a new thread with the right one named in your first message, for example "in `acme/data-pipeline`, fix the failing import." Naming the repository up front is also how you prevent this. If you need another repository mid-thread, ask Claude to add it ("add acme/data-pipeline") and confirm with the **Confirm** button it posts; if the repository isn't allowed for this channel, Claude tells you after you confirm.

### Claude forgot instructions I gave it before

**What you see**

Something you told Claude earlier doesn't stick in later threads.

**What it means**

Claude decides what's worth saving to channel memory, so it may not have kept something you said in passing.

**How to resolve**

To make an instruction stick, say so explicitly, as in `remember for this channel: always post reports as a table`. Keep saved instructions short; the per-channel memory budget is limited, and long entries crowd out everything else. For longer playbooks, store them in a repository Claude can read.

Verify what stuck by asking what it remembers about the channel. See [What Claude Tag remembers](/docs/claude-tag/users/memory).

### A session link Claude posted shows a not-found page

**What you see**

You open a link to a session on claude.ai that Claude posted in Slack, such as the "open the session" link in a routine's completion message, and claude.ai shows a not-found page instead of the session.

**What it means**

A session Claude ran from a channel belongs to Claude's own identity rather than to the person who asked, so claude.ai shows it only to accounts in the Claude organization paired with the workspace, and then only to people who could see the conversation in Slack. Any workspace member can open a session from a public channel; a session from a private channel opens only for members of that channel and the person who started it. Anyone else sees not-found rather than a permission error.

**How to resolve**

Sign in to claude.ai with the account that belongs to the organization paired with your workspace. claude.ai matches you to your Slack identity through a connected Slack account or, failing that, through the email address on your Claude account, so if your Claude email differs from your Slack email, connect your Slack account first; DM `@Claude` and it prompts you. If the session came from a private channel, ask to be added to the channel.

## Access and connections

### A connection my admin added isn't showing up

**What you see**

Your admin added a connection, and Claude in your thread says it doesn't have it.

**What it means**

Claude isn't told about a connection added after its session started, so it doesn't list or offer the new service, even though the connection is usable.

**How to resolve**

Ask Claude to use the service by name; the connection works even though Claude didn't announce it. Or start a new thread, which picks up the connection on its own. For a scheduled job that's missing a connection, edit or recreate the schedule. If the fix worked, asking `@Claude what can you access from this channel?` in a new thread lists the connection.

### Claude says it can't access a channel it read before

**What you see**

One reply surfaces findings from a channel, and a later one says "I can't access that channel." Or Claude says it can't read a private channel it's a member of when you ask from another channel.

**What it means**

This usually doesn't mean access changed.

For a public channel, Claude can search it without being a member, but it can't read the channel directly without being invited, so search results and direct reads come and go differently.

For a private channel, membership isn't the issue. A private channel is readable only from inside it. Even when Claude is a member, it can't read that channel from any other channel or DM.

**How to resolve**

For a public channel Claude needs to read directly, invite it with `/invite @Claude` in that channel, then ask again in a new thread.

For a private channel, ask in that channel itself, inviting Claude there first if it isn't a member. An invite lets Claude work inside the private channel, but doesn't make the channel readable from anywhere else.

### Claude says it can't reach a tool or service

**What you see**

Claude says it has no connection for a service you expected it to reach.

**What it means**

The channel likely hasn't been given a connection for that service; see [what each connection adds](/docs/claude-tag/admins/add-connections).

**How to resolve**

Ask your admin to add one for this channel and send them [the connection scope entry](/docs/claude-tag/admins/troubleshooting#a-connection-works-in-one-channel-but-not-another). Once they have, ask Claude to use the service by name, or start a new thread, which picks up the connection on its own. If the fix worked, asking `@Claude what can you access from this channel?` in a new thread lists the service.

### A connector works on claude.ai but not in Slack

**What you see**

A connector you use on claude.ai is missing when you work with Claude in Slack, or Claude says it has no access to that service.

**What it means**

Where you message Claude determines which connectors apply. A channel session uses the connections an admin attached to it. Claude can also [use your personal connectors there](/docs/claude-tag/concepts/personal-connectors) for your own tasks, after you allow it. A one-to-one DM runs on your own claude.ai account and uses that account's connectors.

You set up and authenticate connectors on claude.ai; Slack has no connector settings of its own. The [settings map](/docs/claude-tag/concepts/settings-map) covers every settings surface.

**How to resolve**

For a channel, ask your admin to [add a connection](/docs/claude-tag/admins/add-connections) for the service. Claude can also use your [personal connectors](/docs/claude-tag/concepts/personal-connectors) for your own tasks in the channel, after you allow it.

For a DM, work through these in order:

1. Check that your Claude account is connected. DM `@Claude` and it prompts you to connect if it isn't.
2. Check that the connector is in [your connectors](https://claude.ai/customize/connectors/yours) on claude.ai and doesn't ask you to connect it.
3. For a custom connector on a Team or Enterprise plan, an Owner adds it to the organization before you can connect it; see [add a connector by URL](/docs/connectors/custom/add-unlisted#add-a-connector-by-url).
4. After connecting or reconnecting the connector on claude.ai, send Claude a new top-level direct message. A session loads its connectors when it starts, so your existing DM threads keep the set they started with and don't pick up the change.

### Claude says it needs Claude Opus 5 to use my personal connectors

**What you see**

You ask Claude in a channel to do something that needs one of your [personal connectors](/docs/claude-tag/concepts/personal-connectors). Claude replies that it can't, because your Claude organization has turned off Claude Opus 5, which it needs to use your personal connectors in Slack.

**What it means**

Tasks that use your personal connectors need Claude Opus 5 turned on for your organization, whichever model your thread runs on. Claude uses Claude Opus 5 for the checks it runs on those tasks. On the Enterprise plan, admins can turn a model off for the whole organization. While Claude Opus 5 is off, Claude declines these tasks and keeps doing other work in the channel.

**How to resolve**

Ask your admin to turn Claude Opus 5 back on for your organization, and send them [the admin controls for personal connectors](/docs/claude-tag/concepts/personal-connectors#admin-controls-for-personal-connectors). Once it's on, ask Claude again in the thread. Your thread keeps running on the model it was already using.

### Claude says it has no internet access or can't open a link

**What you see**

You paste a URL or ask Claude to read a page, and it says the website isn't allowed, the request was blocked, or it lacks internet access. It may find the same page with web search and still not open the link.

**What it means**

Searching and opening a page take different paths. Web search runs on Anthropic's servers and needs no setup, and a search brings back content from the pages it matches, so Claude can often answer from what the search returned. Opening a URL happens from the channel's sandbox, the isolated workspace where Claude runs, and the sandbox reaches only websites your organization's setup allows; the web search setting has no effect on that.

**How to resolve**

Send your admin the link you tried to open along with [the blocked host entry](/docs/claude-tag/admins/troubleshooting#claude-says-a-host-isn%E2%80%99t-allowed-or-it-can%E2%80%99t-reach-the-internet). While you wait, ask Claude to search for the page instead; a search often brings back enough of the content to answer. Once your admin has allowed the website, retry; if it's still blocked, start a fresh thread.

### Claude can't connect over SSH

**What you see**

Claude reports it can't reach a host over SSH, or a database's native protocol times out.

**What it means**

[Agent Proxy](/docs/claude-tag/concepts/agent-identity#agent-proxy) carries HTTP and HTTPS only. A protocol that isn't HTTP, such as SSH or a database's native wire protocol, can't cross the proxy to any host, so this isn't a connection your admin can add.

**How to resolve**

If the service exposes an HTTP API, ask your admin to [add a connection](/docs/claude-tag/admins/add-connections) for that instead.

### You've reached a Claude Tag spend limit

**What you see**

Claude posts one of these messages in the thread.

**Claude Tag spend limit**

> You've reached a Claude Tag spend limit. A Claude.ai organization owner can raise it in Claude.ai admin settings. Once the limit is raised, mention me to retry.

Before you hit the limit, Claude can post a heads-up that starts "Heads up — your organization has used *N%* of its monthly Claude Tag spend limit." for the organization limit, or "Heads up — this channel has used *N%* of its monthly Claude Tag spend limit." for a channel limit.

**Your individual extra usage limit**

In a one-to-one DM, usage is billed to your seat. When your own extra usage limit is the cap, Claude posts:

> You've reached your individual extra usage limit, so I couldn't finish this turn. A Claude.ai organization owner can raise your limit in Claude.ai admin settings (Usage), or it resets when your next usage period starts. Once either happens, mention me to retry.

**Organization extra usage limit**

In a DM or a channel, when your organization's extra usage limit is the cap rather than a Claude Tag spend limit, Claude posts:

> Your organization has reached its extra usage spend limit, so I couldn't finish this turn. A Claude.ai organization owner can raise it in Claude.ai admin settings (Usage), or it resets when the next usage period starts. Once either happens, mention me to retry.

**What it means**

Usage hit a cap. For the **Claude Tag spend limit** message, the cap is a spend limit an admin set, either for the whole organization or [for this channel](/docs/claude-tag/admins/restrict-access#set-spend-limits), and the message reads the same for both.

A rate limit looks similar but is a different problem, and raising the spend limit doesn't clear it. If your message instead says "That message didn't get through to Claude." or begins "Rate-limited delivering that message", requests arrived faster than Claude accepts them at that moment. Wait a few seconds, then send your message again.

**How to resolve**

* For the **Claude Tag spend limit** message, ask your admin to raise the limit; they do so at [`claude.ai/admin-settings/usage/claude-tag`](https://claude.ai/admin-settings/usage/claude-tag). Your admin here is whoever manages your organization's Claude account at claude.ai, not necessarily your Slack administrator.
* For the **Your individual extra usage limit** and **Organization extra usage limit** messages, ask a claude.ai organization owner to raise the limit in the claude.ai admin settings under **Usage**, or wait for it to reset when the next usage period starts.

Once the limit is raised or the period resets, mention Claude in the same thread to retry.

### Can't access this organization when I connect my Claude account

**What you see**

You select **Connect Claude account** in Slack, and the claude.ai page that opens is titled **Can't access this organization**, with this message:

> You don't have access to this organization or it doesn't meet the requirements for Claude for Slack. Contact your organization admin to request access.

**What it means**

Your Slack workspace is connected to a Claude organization, and the connect link opens claude.ai already pointed at that organization. The most common cause of this page is that the claude.ai account signed in on the browser where it opened isn't a member of that organization.

**How to resolve**

1. Check the address after **Signed in as**. If it isn't your work claude.ai account, select **Sign in with a different account** on that page, sign in with your work account, then select **Connect Claude account** in Slack again.
2. If the address is already your work account, ask your Claude admin to check that you're a member of the organization, then select **Connect Claude account** again.

## DMs aren't working

One-to-one DMs run on your own Claude account rather than the organization's agent. To use them, you need either a seat that includes Claude Code or, on the Enterprise plan, Cowork access on a **Standard** seat or a usage-based **Chat** seat. DMs also use the connectors on your own Claude account rather than the channel connections. If channels work but DMs don't, first check that your Claude account is connected; DM `@Claude` and it prompts you to connect if it isn't.

### I get an environment error in a DM

**What you see**

Claude replies in the DM:

> I couldn't find a Claude Code environment for your account. Set one up at claude.ai/code and try again.

**What it means**

One-to-one DMs run on your own claude.ai account rather than the organization's setup, which is why this appears there and not in channels. It's usually a brief lookup failure rather than a missing environment.

**How to resolve**

1. Mention Claude again; the retry usually clears it.
2. If it keeps happening, the environment your account is set to use may no longer be available; check it at [`claude.ai/code`](https://claude.ai/code).

If a channel (not a DM) shows session-start failures that mention an environment, send your admin [the environment scope entry](/docs/claude-tag/admins/troubleshooting#channel-sessions-use-the-wrong-environment-or-can%E2%80%99t-find-one).

### Your Claude account is connected, but it doesn't have access in this organization

**What you see**

Claude replies in the DM:

> Your Claude account is connected, but it doesn't have access in this organization yet, usually because it needs a seat that includes Claude Code. A Claude admin can add one in your organization's settings. Once they do, mention me here and I'll pick this back up.

The Claude app's **Messages** tab and Slack's assistant panel both count as DMs even though neither looks like one, so this message can appear when you thought you were using a channel.

**What it means**

Your seat doesn't qualify for one-to-one DMs. To qualify, you need either a seat that includes Claude Code or, on the Enterprise plan, Cowork access on a **Standard** seat or a usage-based **Chat** seat. Mentioning `@Claude` in a real channel doesn't depend on your seat type and keeps working.

**How to resolve**

Channels keep working while you wait, so mention `@Claude` there if you need an answer now. Then ask your admin (whoever manages your organization's Claude account at claude.ai) about your seat assignment; the [admin entry on this message](/docs/claude-tag/admins/troubleshooting#your-claude-account-is-connected-but-it-doesn%E2%80%99t-have-access-in-this-organization) covers the fix.

### Your Claude admin has disabled sending direct messages to Claude

**What you see**

Claude replies when you DM it or mention it in a group DM:

> Your Claude admin has disabled sending direct messages to Claude.

**What it means**

DMs are turned off organization-wide, which covers group DMs too.

**How to resolve**

Use a channel instead, or ask an Owner of your Claude organization to [turn DMs back on](/docs/claude-tag/admins/restrict-access#allow-or-disable-direct-messages).

### Group DMs aren't supported yet

**What you see**

Claude replies in the group DM:

> Group DMs aren't supported yet. Try a channel or a 1:1 DM instead.

**What it means**

Claude can't answer in this group DM. These are the usual causes:

* The group DM includes someone from another company, through Slack Connect.
* Your company uses Slack Enterprise Grid, and the people in the group DM share no workspace.

**How to resolve**

Ask Claude in a channel or a one-to-one DM instead. If you're an admin, [Group DMs](/docs/claude-tag/admins/restrict-access#group-dms) covers how who is in a group DM, and how Slack shares it, can change whether Claude answers.

### Agents can only be added at the start of direct messages

**What you see**

You mention `@Claude` in a DM you already have with someone else. Slack shows this notice, and Claude doesn't reply:

> Agents can only be added at the start of direct messages.

**What it means**

Slack adds an agent such as Claude to a DM only when the DM is created, so your mention never reaches Claude. The rule is Slack's rather than a Claude setting, so your Claude admin can't change it.

**How to resolve**

Choose where to continue with Claude:

* **In a private channel with the same people**: Slack's notice offers to move this conversation to a private channel that includes Claude. Take that option, then mention `@Claude` in the new channel. If Claude doesn't answer there, or answers with a setup notice, see [Mentioning @Claude does nothing at all](#mentioning-@claude-does-nothing-at-all).
* **In a one-to-one DM**: message Claude directly.

## Related resources

* [Control when Claude Tag responds](/docs/claude-tag/users/when-claude-responds): what makes Claude reply without an @-mention, and the controls that turn those replies off
* [How Claude Tag works](/docs/claude-tag/concepts/how-it-works): why behavior differs by channel and thread
* [Give feedback](https://support.claude.com): report a bug from the thread where it happened