# Use case library
Source: https://claude.com/docs/claude-tag/users/use-cases

Shapes of work teams hand Claude Tag in Slack, each with prompts to paste. See triage, catch-up, docs and tickets, project tracking, data, deals, monitoring, and bug fixes.

Each use case below links to a page with prompts to paste, what it needs connected, and how to set it up to [run on a schedule or watch the channel](/docs/claude-tag/users/proactivity) instead of asking each time.

> [!NOTE]
>
> If typing `@Claude` doesn't show **Claude** with an **APP** badge, the Claude app isn't installed in your Slack workspace; ask your Slack admin to install it. If the mention sends but Claude doesn't reply, ask your Claude organization admin to enable Claude Tag for the channel and send them the [setup guide](/docs/claude-tag/admins/setup-overview).

## All use cases

| Use case | Who it's for | What Claude does | Connections needed |
| :- | :- | :- | :- |
| [Catch up](/docs/claude-tag/users/use-cases/catch-up) | Anyone | Summarizes a thread, a channel, or what's waiting on you | Nothing |
| [Work from your own channel](/docs/claude-tag/users/use-cases/your-own-channel) | Anyone | Answers scratch questions, digests channels you don't follow, and chases what you said you'd do | Nothing (issue tracker or GitHub optional) |
| [Triage requests](/docs/claude-tag/users/use-cases/triage-requests) | Support, ops, IT, any intake channel | Answers what it can, flags duplicates, routes the rest, rolls up themes | Nothing (issue tracker optional for filing) |
| [Turn threads into docs and tickets](/docs/claude-tag/users/use-cases/create-artifacts) | Anyone | Produces a decision doc, status memo, ticket, send-ready reply, or hosted web page from a discussion | Nothing (Drive or issue tracker optional) |
| [Track projects and chase approvals](/docs/claude-tag/users/use-cases/track-projects) | PMs, leads, anyone running a project channel | Posts standing status digests; follows up on stalled sign-offs | Nothing (issue tracker optional) |
| [Find answers in your docs](/docs/claude-tag/users/use-cases/find-answers) | Anyone | Looks up policies, runbooks, prior decisions; replies with the source | Google Drive, Notion, or Confluence |
| [Review documents against a checklist](/docs/claude-tag/users/use-cases/review-documents) | Ops, compliance, anyone reviewing against criteria | Checks documents in a connected tool against a checklist or policy; posts findings per item | Google Drive, Notion, or Confluence |
| [Answer data questions](/docs/claude-tag/users/use-cases/answer-data-questions) | Analysts, data-adjacent teams | Runs warehouse queries, returns charts; or charts from Slack history alone | BigQuery, Snowflake, or Redshift (charts from Slack need none) |
| [Fix bugs](/docs/claude-tag/users/use-cases/fix-bugs) | Engineering | Reproduces the bug, opens a draft PR, follows CI to green | GitHub (Datadog, Sentry optional) |
| [Work with GitHub](/docs/claude-tag/users/use-cases/work-with-github) | Engineering, anyone with repository questions | Answers repository questions in-thread, watches pull requests for you, turns postponed chores into draft PRs | GitHub |
| [Watch monitors and alerts](/docs/claude-tag/users/use-cases/watch-monitors) | On-call, SRE | Checks dashboards on a schedule; investigates alerts before anyone asks | Datadog, Sentry, or PagerDuty |
| [Pull deal and account state](/docs/claude-tag/users/use-cases/pull-deal-state) | Sales, customer success | Answers account questions in-thread; pre-call briefs; weekly pipeline digest | Salesforce, HubSpot, or Gong |
| [Claude Tag for marketing teams](/docs/claude-tag/users/use-cases/marketing-team) | Marketing | Answers policy questions from team docs, drafts from campaign threads, checks lead state, posts a weekly metrics digest | HubSpot or Salesforce, plus Google Drive, Notion, or Confluence; BigQuery or Snowflake for the metrics digest (varies by recipe) |

## Use cases by connection

A connection is a tool an admin linked for the channel. Each one adds a category of work; ask `@Claude what can you access from this channel?` to see which your channel has.

| Connection | Examples | What it adds |
| :- | :- | :- |
| Knowledge and docs | Google Drive, Notion, Confluence | [Find answers in your docs](/docs/claude-tag/users/use-cases/find-answers) |
| Issue tracking | Linear, Jira, Asana | [Turn threads into tickets](/docs/claude-tag/users/use-cases/create-artifacts), [track projects](/docs/claude-tag/users/use-cases/track-projects) |
| Data warehouse | BigQuery, Snowflake | [Answer data questions](/docs/claude-tag/users/use-cases/answer-data-questions) with charts |
| Go-to-market | Salesforce, HubSpot, Gong | [Pull deal and account state](/docs/claude-tag/users/use-cases/pull-deal-state) |
| Monitoring | Datadog, Sentry, PagerDuty | [Watch monitors and alerts](/docs/claude-tag/users/use-cases/watch-monitors) |
| Code | GitHub | [Fix bugs](/docs/claude-tag/users/use-cases/fix-bugs), open pull requests, follow CI |

If a connection your work needs is missing, an admin can [add it](/docs/claude-tag/admins/add-connections).

## Related resources

* [Prompt library](/docs/claude-tag/users/prompt-library): the prompts from every entry, plus the operational ones, on one page
* [Good habits](/docs/claude-tag/users/good-habits): make any of these reliable
* [Set up routines](/docs/claude-tag/users/proactivity): turn any entry into a scheduled job