# Control when Claude Tag responds
Source: https://claude.com/docs/claude-tag/users/when-claude-responds

What Claude Tag does with a channel message nobody tagged it in, and how to turn unprompted replies off for a thread or a channel. Read this if Claude is replying too much, or went quiet.

Claude replies without an @-mention in one-to-one DMs, in any thread it's already part of, and to channel and group DM messages it judges warrant a reply. In a channel, Claude reads the messages and replies to some of them on its own, so an @-mention is how you guarantee a reply, not a requirement for one. This page covers how Claude decides whether to reply to a message nobody tagged it in, how to turn those replies off for a thread or a whole channel, and which messages never get a reply. Work Claude does on a schedule rather than in reply to a message is a [routine](/docs/claude-tag/users/proactivity), which has its own controls.

## What triggers a response

Whether Claude replies to a message without an @-mention depends on where you send it.

| Where you write | Replies without an @-mention? |
| :- | :- |
| A one-to-one DM with Claude | Always. Every message is addressed to Claude already |
| A thread Claude is already in | Yes, unless you've [quieted the thread](#quiet-one-conversation). Once Claude has joined, every reply there reaches it without another mention |
| A channel, top-level | Sometimes, under the default [**How Claude participates**](#turn-automatic-replies-on-or-off) setting. [What Claude does with a channel message](#what-claude-does-with-a-channel-message) describes how it decides. Include `@Claude` to guarantee a reply, or [turn unprompted replies off](#quiet-the-whole-channel) |
| A group DM that includes Claude, top-level | Sometimes. See [When Claude replies in a group DM](/docs/claude-tag/users/group-dms#when-claude-replies-in-a-group-dm) |
| A message another app or bot posted | No. Claude reads it as context. To get a reply, have the app include `@Claude` in its message. [Messages from other apps and bots](#messages-from-other-apps-and-bots) covers when that mention goes unanswered |

When you @-mention Claude in a channel, it reacts to your message with an emoji within a few seconds to show that it picked the message up. The message goes to the channel's own [session](/docs/claude-tag/concepts/glossary#session), the session Claude works from at the channel's top level. It then answers in a thread under your message, or starts a [working session](/docs/claude-tag/concepts/how-it-works) in that thread when the request needs investigation, tools, or a longer exchange.

Once a working session starts, a working indicator with a **Stop** button appears at the bottom of the thread. A reaction with no indicator means Claude picked your message up and is either still deciding or answering directly in the thread, not that it missed you.

You can change how much Claude replies on its own. You can [quiet a single thread](#quiet-one-conversation), [turn unprompted replies off for a whole channel](#turn-automatic-replies-on-or-off), or [tell Claude which kinds of untagged messages to answer](#what-claude-does-with-a-channel-message).

## What Claude does with a channel message

Under the default [**Respond automatically**](#turn-automatic-replies-on-or-off) option, Claude reads top-level messages and thread replies in a channel it belongs to, whether anyone tagged it or not, and it can [stop reading the channel](#when-claude-stops-reading-a-channel). For each message, it decides what to do from the channel's recent messages, the channel's [memory](/docs/claude-tag/users/memory), and any instructions your admin has set or a channel member has asked it to remember, and does one of these things.

* **Nothing.** This is the usual outcome, especially in a channel where nobody has told Claude which kinds of messages to answer.
* **An offer to help.** When a thread leaves a concrete next step Claude could take for someone, Claude may offer in that thread to take it. The offer is either a one-line reply everyone can see or a [private suggestion](#private-suggestions-from-claude) only that person can see.
* **A short reply in a thread under the message.** Claude may reply on its own when it already has the answer, from the channel's history or its memory, and the answer fits in one message. Replies of this kind carry the plain name **Claude**; see [The name on a reply](#the-name-on-a-reply).
* **A working session in the message's thread.** When a message needs investigation, tools, or a longer exchange, Claude starts a working session there and posts the work in that thread. For an untagged message, Claude does this only when someone in the channel has told it to pick up that kind of work, as described below the list.
* **A hand-off to work already in progress.** When a message adds to something Claude is already working on in another thread, for example a new detail about a bug it's investigating, Claude passes the message to that working session instead of replying. Claude posts nothing in the channel when it does this; anything the new information changes, it reports in the thread where the work is happening.

To have Claude answer more kinds of untagged messages in a channel, tell it which kinds, in the channel, and ask it to remember. For example, `@Claude remember for this channel: answer questions about the deploy process without waiting to be tagged` saves the instruction to channel memory, and Claude applies it to everyone's messages there. Claude also records in channel memory whether people in the channel act on its unprompted replies or ignore them, and replies less in a channel that ignores them. [What Claude Tag remembers](/docs/claude-tag/users/memory) covers how to see and change what it saved.

### Private suggestions from Claude

A private suggestion is a card Claude posts in a thread that only one person in the channel can see. It's labeled "From Claude, only you can see this" and states what Claude offers to do for you, with two buttons.

* **Yes, do it**: Claude takes the suggestion as your request and starts on it in the thread. The card disappears, and a message everyone in the thread can see says you accepted the suggestion and quotes it.
* **No thanks**: the card disappears, and Claude posts nothing.

A suggestion expires after a day. To have Claude do the work after that, @-mention Claude in the thread. To stop suggestions for yourself or for a whole channel, see [Stop private suggestions](#stop-private-suggestions).

## Turn automatic replies on or off

Each channel's **How Claude participates** setting controls when Claude replies to the channel's messages.

| Option | What Claude does |
| :- | :- |
| **Only when @-mentioned** | Waits for a person to @-mention it. In a thread it's already part of, it can also reply without a mention |
| **Respond automatically** (the default) | May reply to a message it judges warrants one, as [What Claude does with a channel message](#what-claude-does-with-a-channel-message) describes |
| **Always awake** | Replies as it does under **Respond automatically**, and [keeps reading the channel](#when-claude-stops-reading-a-channel) however quiet or busy the channel gets |
| **Start a thread session for every top-level message** | Starts a [working session](/docs/claude-tag/concepts/how-it-works) in a thread under a workspace member's new top-level message, whether the message tags Claude or not. Some messages don't start one |

Each channel has its own copy of the setting, and there is no workspace- or organization-wide version. To make Claude mention-only across many channels, select **Only when @-mentioned** in each one.

All three places below change the same setting, so a change you make in one appears in the others.

| Where | How |
| :- | :- |
| In Slack | Ask Claude in the channel, for example "@Claude only respond in this channel when someone @-mentions you" or "@Claude respond to messages here even when nobody mentions you." Claude confirms the change. |
| The channel's Configure page | Open the **Configure** link in the footer of any Claude reply in the channel, switch the **Respond automatically** toggle, and click **Save**. See [Configure Claude for a channel](/docs/claude-tag/users/good-habits#configure-claude-for-a-channel). |
| Claude Tag admin settings (Owners and Claude Tag admins) | Go to [**Organization settings > Claude Tag**](https://claude.ai/admin-settings/claude-tag?access=channels), select the channel on the **Channels** tab, and switch **Respond automatically** on the channel's **General** tab. |

An Owner or a [Claude Tag admin](/docs/claude-tag/admins/restrict-access#delegate-claude-tag-administration) can set [**Channel member edits**](/docs/claude-tag/admins/attach-to-scope#restrict-who-can-set-channel-instructions) to **Block** for a channel, a workspace, or all of Slack. When the setting is **Block**, Claude declines to change **How Claude participates** when anyone asks in Slack, and channel members can't change **How Claude participates** on the channel's Configure page. An Owner or a Claude Tag admin can still change the setting in Claude Tag admin settings, and a [channel manager](/docs/claude-tag/admins/restrict-access#delegate-channel-setup-to-channel-managers) can still change it on the Configure page of a channel assigned to them.

The setting covers the channel's messages, not DMs. To quiet a single thread instead of the whole channel, [ask Claude in that thread](#quiet-one-conversation).

Until Claude has joined a channel, you see "@-mention Claude in this channel to activate" in place of the options under **How Claude participates**, both on the Configure page and on the channel's page in Claude Tag admin settings. You see the same line in a channel shared across workspaces that all belong to your Claude organization, because Claude runs there with your organization's default settings only. [Messages that never get a reply](#messages-that-never-get-a-reply) covers shared channels in more detail.

> [!NOTE]
>
> Separately from **How Claude participates**, an Owner or a Claude Tag admin can [turn Claude off in channels](/docs/claude-tag/admins/workspaces#turn-claude-tag-on-or-off-and-set-the-version-for-a-scope).

## Messages from other apps and bots

Claude reads a message that another Slack app or bot posts as channel context, and replies to it only when the message includes `@Claude`. Claude treats alerts an integration posts, messages a Slack workflow posts, and messages from any other bot the same way.

A bot's `@Claude` at the channel's top level gets a reply in a thread under that message, unless any of these is true:

* The channel's [**Respond automatically**](#turn-automatic-replies-on-or-off) setting is off.
* The channel is a [Slack Connect channel](/docs/claude-tag/admins/restrict-access#when-claude-does-not-answer-in-a-slack-connect-channel), shared with another company. Claude reads what apps, bots, and workflows post there as context but doesn't reply to them.

A person's mention reaches Claude in each of these cases.

Because Claude reads those messages, when a person asks about an alert a bot posted, Claude can answer from it. To have Claude act on what an integration posts, mention it in the channel or in the message's thread. For example, reply to a bot-posted alert with `@Claude triage this`. To have Claude check the channel on a schedule and post what needs attention, set up a [routine](/docs/claude-tag/users/proactivity).

## The name on a reply

Claude doesn't post every reply under the same display name. The name shows which kind of work produced the reply, in two forms:

* **Claude**, the name alone: the reply comes from Claude's ambient presence in the channel, including unprompted replies
* **Claude** followed by a short description of the task in square brackets: the reply comes from a [working session](/docs/claude-tag/concepts/how-it-works) handling that task in its thread. The description changes with every task, so a channel might show something like `Claude [reviewing the launch checklist]`, `Claude [debugging a failing deploy]`, or `Claude [summarizing customer feedback]`.

## Make a channel quieter

If Claude is replying to messages that weren't meant for it, turn that down from inside the channel.

### Quiet one conversation

Tell Claude in the thread to respond only when mentioned.

```text wrap theme={null}
@Claude only respond when I @-mention you
```

Claude stops following that thread, and the rest of the channel is unaffected. This is the fix when one busy thread is the noise. The [`!mute` command](/docs/claude-tag/users/commands#mute-or-unmute-a-thread) goes further and silences the thread entirely; `@Claude !unmute`, or an @-mention that carries a request, turns it back on. Selecting the thumbs-down button under one of Claude's replies also mutes the thread, as [Thumbs-down button and muting](/docs/claude-tag/users/commands#thumbs-down-button-and-muting) describes.

### Quiet the whole channel

Set the channel's [**How Claude participates**](#turn-automatic-replies-on-or-off) setting to **Only when @-mentioned**. From Slack, ask Claude directly.

```text wrap theme={null}
@Claude only respond in this channel when someone @-mentions you directly.
```

Claude confirms the change, which is channel-wide, not just for you. You can make the same change under **How Claude participates** on the channel's Configure page, and an Owner or a [Claude Tag admin](/docs/claude-tag/admins/restrict-access#delegate-claude-tag-administration) can change it in [Claude Tag admin settings](https://claude.ai/admin-settings/claude-tag). If Claude declines because an Owner or a Claude Tag admin has locked the channel's settings, ask one of them to make the change in Claude Tag admin settings, as [Turn automatic replies on or off](#turn-automatic-replies-on-or-off) describes.

Threads Claude already joined keep forwarding replies, so quiet those individually with the in-thread line above. The [`!mute` command](/docs/claude-tag/users/commands#mute-or-unmute-a-thread) quiets one thread at a time and does nothing at a channel's top level.

### Stop private suggestions

You can stop [private suggestions](#private-suggestions-from-claude) for yourself or for everyone in a channel.

* **For yourself**: open the **⋯** menu on a suggestion and select **Mute for a week**. The channel's [Configure page](/docs/claude-tag/users/good-habits#configure-claude-for-a-channel) opens and mutes suggestions for you for 7 days, in every channel of your organization. Other people still get theirs. To end the mute early, select **Unmute** in the "Suggestions muted for you" bar on any channel's Configure page. A suggestion in a channel without a Configure page has no **⋯** menu, but a mute you set from another channel's suggestion covers it.
* **For the whole channel**: select **Only when @-mentioned** under **How Claude participates**, as [Turn automatic replies on or off](#turn-automatic-replies-on-or-off) describes. Claude then sends no suggestions in that channel.

### Remove Claude Tag from the channel

When quieting isn't enough, end Claude's presence in the channel.

```text wrap theme={null}
/remove @Claude
```

Claude can no longer read or post in that channel. Any member can run this unless your Slack admin restricts the command. Admins have further options, through full removal from the workspace, on [Restrict where Claude Tag operates](/docs/claude-tag/admins/restrict-access).

## When Claude stops reading a channel

Under the default [**Respond automatically**](#turn-automatic-replies-on-or-off) option, unless the channel is [attached to on-call](/docs/claude-tag/admins/setup-oncall), Claude can stop reading the channel's top-level messages and messages in threads it isn't part of when either of these happens:

* **Message volume.** Claude counts the messages posted in the channel since it last posted there itself, and can stop reading when the count gets high enough.
* **Inactivity.** Claude can stop reading if it hasn't posted or been @-mentioned in the channel for a while.

Claude posts no notice when it stops.

To get Claude's attention again, mention `@Claude` in the channel. A mention from a person reaches Claude in both situations, and once Claude posts its reply, it reads the channel's messages again. A mention inside another app's or bot's message works the same way, except in the [cases that block a bot's reply](#messages-from-other-apps-and-bots).

If unprompted replies don't come back after Claude answers a mention, check **How Claude participates** on the channel's [Configure page](/docs/claude-tag/users/good-habits#configure-claude-for-a-channel). Answering a mention doesn't change the setting, so if the page shows **Only when @-mentioned**, change it to **Respond automatically** in one of the three places listed in [Turn automatic replies on or off](#turn-automatic-replies-on-or-off).

## Messages that never get a reply

A few cases produce silence even when the message includes a mention:

* **Editing a message to add the mention.** An edit doesn't trigger a response. Delete the message and send a new one with `@Claude` included.
* **Channels with guest accounts.** By default, Claude is off in channels that include guests; an Owner or a Claude Tag admin can turn it on for a channel, a workspace, or all of Slack. Ask whoever runs your Claude plan, or send them [the guest access setting](/docs/claude-tag/admins/restrict-access#restrict-guest-channels).
* **Channels shared across workspaces connected to different Claude organizations.** Every workspace where Claude runs is connected to a Claude organization, the account a company sets up for Claude. When a channel is shared across workspaces connected to different Claude organizations, Claude won't reply there and posts a refusal message instead. You can't tell from Slack how a workspace is connected; the refusal message itself is the signal. Use a channel that belongs to one workspace, or send Claude a DM.
* **Slack Connect channels.** By default, Claude is off in [channels shared with another company](/docs/claude-tag/admins/restrict-access#slack-connect-channels), and a mention there gets no reply and no notice. An Owner or a Claude Tag admin can turn it on for a channel, a workspace, or all of Slack. Ask whoever runs your Claude plan to change [**How should Claude work in channels with guests**](/docs/claude-tag/admins/restrict-access#slack-connect-channels).

When the workspaces sharing a channel all belong to one Claude organization and an admin hasn't turned Claude off for these channels, Claude replies there, but with only your organization's default access and settings. The repositories, instructions, and memory set up for that channel or its workspaces don't apply, and Claude posts a notice in the thread explaining this from time to time. The guest check above still applies first where guest access is restricted.

To confirm a channel's setting, check **How Claude participates** on its [Configure page](/docs/claude-tag/users/good-habits#configure-claude-for-a-channel). To confirm an instruction Claude saved, ask `@Claude what do you remember about responding in this channel?`, and see [What Claude Tag remembers](/docs/claude-tag/users/memory) for where instructions are stored and how to change them.

## Related resources

* [Customize Claude Tag](/docs/claude-tag/admins/customize): the settings only an admin can change, if channel memory isn't enough
* [Restrict where Claude Tag operates](/docs/claude-tag/admins/restrict-access): the admin-side controls, from guest channels to full removal